---
title: C# SDK
url: https://platform.claude.com/docs/en/cli-sdks-libraries/sdks/csharp
description: Install and configure the Anthropic C# SDK for .NET applications with IChatClient integration
---

The Anthropic C# SDK provides convenient access to the Claude API from applications written in C#.

<Info>
  This page covers what’s specific to the C# SDK. To use Claude’s features, such as tools and structured outputs, see the guides in the [Features overview](https://platform.claude.com/docs/en/build-with-claude/overview). For every API method and parameter, see the [C# API Reference](https://platform.claude.com/docs/en/api/csharp).
</Info>

<Warning>
  As of version 10+, the `Anthropic` package is now the official Anthropic SDK for C#. Package versions 3.X and below were previously used for the tryAGI community-built SDK, which has moved to [`tryAGI.Anthropic`](https://www.nuget.org/packages/tryagi.Anthropic/). If you need to continue using the former client in your project, update your package reference to `tryAGI.Anthropic`.
</Warning>

## Installation

Install the package from [NuGet](https://www.nuget.org/packages/Anthropic):

```bash
dotnet add package Anthropic
```

## Requirements

This library requires .NET Standard 2.0 or later.

## Usage

```csharp
using System;
using Anthropic;
using Anthropic.Models.Messages;

AnthropicClient client = new();

MessageCreateParams parameters = new()
{
    MaxTokens = 1024,
    Messages = [new UserMessageParam { Content = "Hello, Claude" }],
    Model = Model.ClaudeOpus5_6,
};

var message = await client.Messages.Create(parameters);

foreach (var block in message.Content)
{
    if (block.TryPickText(out var textBlock))
    {
        Console.WriteLine(textBlock.Text);
    }
}
```

For authentication options, including Workload Identity Federation, see [Authentication](https://platform.claude.com/docs/en/manage-claude/authentication). If your API key is a [personal or service account key](https://platform.claude.com/docs/en/manage-claude/api-keys#key-types) scoped to the organization, set the workspace ID in the `anthropic-workspace-id` request header. For this SDK’s per-request option, see [Select a workspace](https://platform.claude.com/docs/en/manage-claude/api-keys#select-a-workspace) on the Developer API keys page.

## Client configuration

Configure the client using environment variables:

```csharp
using Anthropic;

// Configured using the ANTHROPIC_API_KEY, ANTHROPIC_AUTH_TOKEN, and ANTHROPIC_BASE_URL environment variables
AnthropicClient client = new();
```

Or manually:

```csharp
using Anthropic;

AnthropicClient client = new() { ApiKey = "my-anthropic-api-key" };
```

Or using a combination of the two approaches.

The options in this table set the credential and the base URL. Other sections cover more options, such as [request timeouts](https://platform.claude.com/docs/en/cli-sdks-libraries/sdks/csharp#timeouts) and [retry settings](https://platform.claude.com/docs/en/cli-sdks-libraries/sdks/csharp#retries).

| Property | Environment variable | Default value |
| ----- | ----- | ----- |
| `ApiKey` | `ANTHROPIC_API_KEY` | None |
| `AuthToken` | `ANTHROPIC_AUTH_TOKEN` | None |
| `BaseUrl` | `ANTHROPIC_BASE_URL` | `"https://api.anthropic.com"` |

To call the API, the client needs a credential. Without one, the API returns a 401 error. The client can find one from a [CLI sign-in](https://platform.claude.com/docs/en/cli-sdks-libraries/cli/authentication) or [Workload Identity Federation](https://platform.claude.com/docs/en/manage-claude/workload-identity-federation), so you don’t have to set one with these options.

To pass a credential yourself, set `AuthToken` to an access token, such as one that federation issues, or set `ApiKey` to a [Developer API key](https://platform.claude.com/docs/en/manage-claude/api-keys). For which source wins, see the SDK’s [credential precedence](https://platform.claude.com/docs/en/manage-claude/wif-reference#credential-precedence).

### Modifying configuration

To temporarily use a modified client configuration, while reusing the same connection and thread pools, call `WithOptions` on any client or service:

```csharp
using System;

var message = await client
    .WithOptions(options =>
        options with
        {
            BaseUrl = "https://example.com",
            Timeout = TimeSpan.FromSeconds(42),
        }
    )
    .Messages.Create(parameters);

Console.WriteLine(message);
```

You can use a [`with` expression](https://learn.microsoft.com/en-us/dotnet/csharp/language-reference/operators/with-expression) to construct the modified options.

The `WithOptions` method does not affect the original client or service.

## Streaming

The SDK defines methods that return response “chunk” streams, where each chunk can be individually processed as soon as it arrives instead of waiting on the full response. Streaming methods generally correspond to [SSE](https://developer.mozilla.org/en-US/docs/Web/API/Server-sent_events) or [JSONL](https://jsonlines.org) responses.

A streaming method always has a `Streaming` suffix in its name, even if it doesn’t have a non-streaming variant.

These streaming methods return [`IAsyncEnumerable`](https://learn.microsoft.com/en-us/dotnet/api/system.collections.generic.iasyncenumerable-1):

```csharp
using System;
using Anthropic;
using Anthropic.Models.Messages;

AnthropicClient client = new();

MessageCreateParams parameters = new()
{
    MaxTokens = 1024,
    Messages = [new UserMessageParam { Content = "Hello, Claude" }],
    Model = Model.ClaudeOpus5_6,
};

await foreach (var message in client.Messages.CreateStreaming(parameters))
{
    Console.WriteLine(message);
}
```

## Error handling

The SDK throws `AnthropicApiException` when the API returns an error response and `AnthropicIOException` when the SDK can’t connect to the API. These and the SDK’s other exceptions extend `AnthropicException`. [SDK error types](https://platform.claude.com/docs/en/api/errors#sdk-error-types) lists the cases (including errors in a stream), and [Handle errors](https://platform.claude.com/docs/en/api/handle-errors) shows how to catch these exceptions.

## Retries

By default, the SDK retries certain errors up to two times (three attempts in all).

The SDK retries the following error types:

* Connection errors and timeouts
* 408 Request Timeout
* 409 Conflict
* 429 Too Many Requests
* 5xx server errors

If a response has an `x-should-retry` header (`true` or `false`), the SDK follows it instead of the status. Between attempts, the SDK waits as long as the `retry-after` header says, or it uses a short exponential backoff.

To set a custom number of retries, configure the client using the `MaxRetries` property:

```csharp
using Anthropic;

AnthropicClient client = new() { MaxRetries = 3 };
```

Or configure a single method call using `WithOptions`:

```csharp
using System;

var message = await client
    .WithOptions(options =>
        options with { MaxRetries = 3 }
    )
    .Messages.Create(parameters);

Console.WriteLine(message);
```

## Timeouts

By default, non-streaming requests time out after 10 minutes. If `MaxTokens` is below 20,000, the timeout is shorter, down to 30 seconds.

To set a custom timeout, configure the client using the `Timeout` option:

```csharp
using System;
using Anthropic;

AnthropicClient client = new() { Timeout = TimeSpan.FromSeconds(42) };
```

Or configure a single method call using `WithOptions`:

```csharp
using System;

var message = await client
    .WithOptions(options =>
        options with { Timeout = TimeSpan.FromSeconds(42) }
    )
    .Messages.Create(parameters);

Console.WriteLine(message);
```

By default, a stream that has started fails after 5 minutes with no data. To change that limit, set `StreamIdleTimeout` on the client or in `WithOptions` (`Timeout.InfiniteTimeSpan` for no limit).

## Pagination

The SDK defines methods that return paginated lists of results. It provides convenient ways to access the results either one page at a time or item-by-item across all pages.

### Auto-pagination

To iterate through all results across all pages, use the `Paginate` method, which automatically fetches more pages as needed. The method returns an [`IAsyncEnumerable`](https://learn.microsoft.com/en-us/dotnet/api/system.collections.generic.iasyncenumerable-1):

```csharp
using System;

var page = await client.Messages.Batches.List(parameters);
await foreach (var item in page.Paginate())
{
    Console.WriteLine(item);
}
```

### Manual pagination

To access individual page items and manually request the next page, use the `Items` property, and `HasNext` and `Next` methods:

```csharp
var page = await client.Messages.Batches.List();
while (true)
{
    foreach (var item in page.Items)
    {
        Console.WriteLine(item);
    }
    if (!page.HasNext())
    {
        break;
    }
    page = await page.Next();
}
```

## Response validation

In rare cases, the API might return a response that doesn’t match the expected type. By default, the SDK does not throw an exception in this case. It throws `AnthropicInvalidDataException` only if you directly access the property.

If you would prefer to check that the response is completely well-typed upfront, then either call `Validate`:

```csharp
var message = await client.Messages.Create(parameters);
message.Validate();
```

Or configure the client using the `ResponseValidation` option:

```csharp
using Anthropic;

AnthropicClient client = new() { ResponseValidation = true };
```

Or configure a single method call using `WithOptions`:

```csharp
using System;

var message = await client
    .WithOptions(options =>
        options with { ResponseValidation = true }
    )
    .Messages.Create(parameters);

Console.WriteLine(message);
```

## IChatClient integration

The SDK provides an implementation of the `IChatClient` interface from the `Microsoft.Extensions.AI.Abstractions` library. This allows `AnthropicClient` (and `Anthropic.Services.IBetaService`) to be used with other libraries that integrate with these core abstractions. For example, tools in the MCP C# SDK (`ModelContextProtocol`) library can be used directly with an `AnthropicClient` exposed through `IChatClient`.

```csharp
using Anthropic;
using Microsoft.Extensions.AI;
using ModelContextProtocol.Client;

// Configured using the ANTHROPIC_API_KEY, ANTHROPIC_AUTH_TOKEN, and ANTHROPIC_BASE_URL environment variables
AnthropicClient client = new();

IChatClient chatClient = client.AsIChatClient("claude-opus-5-6")
    .AsBuilder()
    .UseFunctionInvocation()
    .Build();

// Using McpClient from the MCP C# SDK
McpClient learningServer = await McpClient.CreateAsync(
    new HttpClientTransport(new() { Endpoint = new("https://learn.microsoft.com/api/mcp") }));

ChatOptions options = new() { Tools = [.. await learningServer.ListToolsAsync()] };

Console.WriteLine(await chatClient.GetResponseAsync("Tell me about IChatClient", options));
```

## Requests and responses

To send a request to the Claude API, build an instance of a `Params` class and pass it to the corresponding client method. When the response is received, it’s deserialized into an instance of a C# class.

For example, `client.Messages.Create` takes an instance of `MessageCreateParams` and returns an instance of `Task<Message>`.

## Advanced usage

### Binary responses

The SDK defines methods that return binary responses, which are used for API responses that shouldn’t necessarily be parsed, such as non-JSON data.

These methods return `HttpResponse`:

```csharp
using System;
using Anthropic.Models.Files;

FileDownloadParams parameters = new() { FileID = "file_id" };

var response = await client.Files.Download(parameters);

Console.WriteLine(response);
```

To save the response content to a file, or any [`Stream`](https://learn.microsoft.com/en-us/dotnet/api/system.io.stream), use the [`CopyToAsync`](https://learn.microsoft.com/en-us/dotnet/api/system.io.stream.copytoasync) method:

```csharp
using System.IO;
using Anthropic;
using Anthropic.Models.Files;

AnthropicClient client = new();

FileDownloadParams parameters = new() { FileID = "file_011CNha8iCJcU1wXNR6q4V8w" };
var path = "/home/user/documents/report.pdf";

using var response = await client.Files.Download(parameters);
using var contentStream = await response.ReadAsStream();
using var fileStream = File.Open(path, FileMode.Create);
await contentStream.CopyToAsync(fileStream); // Or any other Stream
```

### Raw responses

The SDK defines methods that deserialize responses into instances of C# classes. To access response headers, status code, or the raw response body, prefix any HTTP method call on a client or service with `WithRawResponse`:

```csharp
var response = await client.WithRawResponse.Messages.Create(parameters);
var statusCode = response.StatusCode;
var headers = response.Headers;
```

The raw `HttpResponseMessage` can also be accessed through the `RawMessage` property.

For non-streaming responses, you can deserialize the response into an instance of a C# class if needed:

```csharp
using System;
using Anthropic.Models.Messages;

var response = await client.WithRawResponse.Messages.Create(parameters);
Message deserialized = await response.Deserialize();
Console.WriteLine(deserialized);
```

For streaming responses, you can deserialize the response to an `IAsyncEnumerable` if needed:

```csharp
using System;

var response = await client.WithRawResponse.Messages.CreateStreaming(parameters);
await foreach (var item in response.Enumerate())
{
    Console.WriteLine(item);
}
```

### Logging

The SDK has no logging option. To log requests, write a middleware with `Handler.Create()` and set it in `Handlers` when you create the client. For an example, see the [Registering middleware](https://platform.claude.com/docs/en/cli-sdks-libraries/middleware#registering-middleware) section of the SDK middleware page.

### OpenTelemetry tracing

When your application adds the SDK’s sources to its OpenTelemetry tracer provider with `AddSource("com.anthropic.sdk.csharp*")`, the SDK emits a span for each request that it sends. To send the spans to your observability platform, see [Set up OpenTelemetry with the Anthropic SDK](https://platform.claude.com/docs/en/manage-claude/opentelemetry/sdk).

### Undocumented API functionality

The SDK is typed for convenient usage of the documented API. However, it also supports working with undocumented or not yet supported parts of the API.

## Platform integrations

<Note>
  For detailed platform setup guides with code examples, see:

  * [Amazon Bedrock (`bedrock-mantle`)](https://platform.claude.com/docs/en/build-with-claude/claude-in-amazon-bedrock)
  * [Amazon Bedrock (`bedrock-runtime`)](https://platform.claude.com/docs/en/build-with-claude/claude-on-amazon-bedrock-legacy)
  * [Claude Platform on AWS](https://platform.claude.com/docs/en/build-with-claude/claude-platform-on-aws)
  * [Claude Models on Google Cloud (Google managed)](https://platform.claude.com/docs/en/build-with-claude/claude-models-on-google-cloud/google-managed)
  * [Microsoft Foundry](https://platform.claude.com/docs/en/build-with-claude/claude-in-microsoft-foundry)

  See also [Claude Models on Google Cloud (Anthropic managed)](https://platform.claude.com/docs/en/build-with-claude/claude-models-on-google-cloud/anthropic-managed).
</Note>

The C# SDK supports the following platforms through separate NuGet packages:

* **Claude Models on Google Cloud (Google managed):** `Anthropic.Vertex`. See [Claude Models on Google Cloud (Google managed)](https://platform.claude.com/docs/en/build-with-claude/claude-models-on-google-cloud/google-managed) for client setup.

* **Bedrock:** `Anthropic.Bedrock`. Which client you use depends on the endpoint:

  * **`bedrock-mantle`:** `AnthropicBedrockMantleClient`. It takes an optional `MantleAwsClientOptions` config object.
  * **`bedrock-runtime`:** `AnthropicBedrockClient`, for the `InvokeModel` API. It accepts `AnthropicBedrockCredentialsHelper.FromEnv()` or explicit credentials.

* **Claude Platform on AWS:** `Anthropic.Aws`. Use `AnthropicAwsClient`; set `WorkspaceId` on the client or the `ANTHROPIC_AWS_WORKSPACE_ID` environment variable (see [Workspaces](https://platform.claude.com/docs/en/build-with-claude/claude-platform-on-aws#workspaces)). Available in beta.

* **Foundry:** `Anthropic.Foundry`. Use `AnthropicFoundryClient` with `DefaultAnthropicFoundryCredentials.FromEnv()` or explicit credentials.

The C# SDK also supports Claude Models on Google Cloud (Anthropic managed) through `AnthropicGoogleCloudClient`, from the `Anthropic.GoogleCloud` package. This client is in beta. Set `WorkspaceId` on an optional `GoogleCloudClientOptions` value, or set the `ANTHROPIC_GOOGLE_CLOUD_WORKSPACE_ID` environment variable. See [Project, location, and workspace resolution](https://platform.claude.com/docs/en/build-with-claude/claude-models-on-google-cloud/anthropic-managed#project-location-and-workspace-resolution).

## Semantic versioning

This package generally follows [SemVer](https://semver.org/spec/v2.0.0.html) conventions, though certain backward-incompatible changes may be released as minor versions:

1. Changes to library internals that are technically public but not intended or documented for external use.
2. Changes that aren’t expected to impact the vast majority of users in practice.

Backward compatibility is taken seriously to ensure you can rely on a smooth upgrade experience.

Every request to the Claude API uses an API version. With this SDK, your requests use the API version that was current when your SDK’s major version was released, so you move to a new API version by upgrading to a new major version. Version 13.0.0 is the first to use `2026-10-21`. See [Migrating to API version 2026-10-21](https://platform.claude.com/docs/en/api/migration-2026-10-21#upgrade) for how to upgrade.

## Additional resources

* [GitHub repository](https://github.com/anthropics/anthropic-sdk-csharp)
* [NuGet package](https://www.nuget.org/packages/Anthropic)
* [C# API Reference](https://platform.claude.com/docs/en/api/csharp)
* [Streaming Messages](https://platform.claude.com/docs/en/build-with-claude/streaming)