---
title: Go SDK
url: https://platform.claude.com/docs/en/cli-sdks-libraries/sdks/go
description: Install and configure the Anthropic Go SDK with context-based cancellation and functional options
---

The Anthropic Go library provides convenient access to the Claude API from applications written in Go.

<Info>
  This page covers what’s specific to the Go SDK. To use Claude’s features, such as tools and structured outputs, see the guides in the [Features overview](https://platform.claude.com/docs/en/build-with-claude/overview). For every API method and parameter, see the [Go API Reference](https://platform.claude.com/docs/en/api/go).
</Info>

## Installation

```go
import (
	"github.com/anthropics/anthropic-sdk-go/v2" // imported as anthropic
)
```

Install with `go get`:

```bash
go get github.com/anthropics/anthropic-sdk-go/v2
```

## Requirements

This library requires Go 1.25+.

## Usage

```go
package main

import (
	"context"
	"fmt"

	"github.com/anthropics/anthropic-sdk-go/v2"
	"github.com/anthropics/anthropic-sdk-go/v2/option"
)

func main() {
	client := anthropic.NewClient(
		option.WithAPIKey("my-anthropic-api-key"), // defaults to os.LookupEnv("ANTHROPIC_API_KEY")
	)
	message, err := client.Messages.New(context.TODO(), anthropic.MessageNewParams{
		MaxTokens: 1024,
		Messages: []anthropic.MessageParam{
			anthropic.NewUserMessage(anthropic.NewTextBlock("What is a quaternion?")),
		},
		Model: anthropic.ModelClaudeOpus5_6,
	})
	if err != nil {
		panic(err.Error())
	}
	for _, block := range message.Content {
		if textBlock, ok := block.AsAny().(anthropic.TextBlock); ok {
			fmt.Println(textBlock.Text)
		}
	}
}
```

For authentication options, including Workload Identity Federation, see [Authentication](https://platform.claude.com/docs/en/manage-claude/authentication). If your API key is a [personal or service account key](https://platform.claude.com/docs/en/manage-claude/api-keys#key-types) scoped to the organization, set the workspace ID in the `anthropic-workspace-id` request header. For this SDK’s per-request option, see [Select a workspace](https://platform.claude.com/docs/en/manage-claude/api-keys#select-a-workspace) on the Developer API keys page.

<AccordionGroup>
  <Accordion title="Conversations">
    ```go
    messages := []anthropic.MessageParam{
    	anthropic.NewUserMessage(anthropic.NewTextBlock("What is my first name?")),
    }

    message, err := client.Messages.New(context.TODO(), anthropic.MessageNewParams{
    	Model:     anthropic.ModelClaudeOpus5_6,
    	Messages:  messages,
    	MaxTokens: 1024,
    })
    if err != nil {
    	panic(err)
    }

    fmt.Printf("%+v\n", message.Content)

    messages = append(messages, message.ToParam())
    messages = append(messages, anthropic.NewUserMessage(
    	anthropic.NewTextBlock("My full name is John Doe"),
    ))

    message, err = client.Messages.New(context.TODO(), anthropic.MessageNewParams{
    	Model:     anthropic.ModelClaudeOpus5_6,
    	Messages:  messages,
    	MaxTokens: 1024,
    })
    if err != nil {
    	panic(err)
    }

    fmt.Printf("%+v\n", message.Content)
    ```
  </Accordion>

  <Accordion title="System prompts">
    ```go
    message, err := client.Messages.New(context.TODO(), anthropic.MessageNewParams{
    	Model:     anthropic.ModelClaudeOpus5_6,
    	MaxTokens: 1024,
    	System: []anthropic.TextBlockParam{
    		{Text: "Be very serious at all times."},
    	},
    	Messages: messages,
    })
    if err != nil {
    	panic(err)
    }
    fmt.Printf("%+v\n", message.Content)
    ```
  </Accordion>

  <Accordion title="Streaming">
    ```go
    content := "What is a quaternion?"

    stream := client.Messages.NewStreaming(context.TODO(), anthropic.MessageNewParams{
    	Model:     anthropic.ModelClaudeOpus5_6,
    	MaxTokens: 1024,
    	Messages: []anthropic.MessageParam{
    		anthropic.NewUserMessage(anthropic.NewTextBlock(content)),
    	},
    })

    message := anthropic.Message{}
    for stream.Next() {
    	event := stream.Current()
    	err := message.Accumulate(event)
    	if err != nil {
    		panic(err)
    	}

    	switch eventVariant := event.AsAny().(type) {
    	case anthropic.ContentBlockDeltaEvent:
    		switch deltaVariant := eventVariant.Delta.AsAny().(type) {
    		case anthropic.TextDelta:
    			print(deltaVariant.Text)
    		}

    	}
    }

    if stream.Err() != nil {
    	panic(stream.Err())
    }
    ```
  </Accordion>

  <Accordion title="Tool calling">
    ```go
    package main

    import (
    	"context"
    	"encoding/json"
    	"fmt"

    	"github.com/anthropics/anthropic-sdk-go/v2"
    	"github.com/invopop/jsonschema"
    )

    func main() {
    	client := anthropic.NewClient()

    	content := "Where is San Francisco?"

    	println("[user]: " + content)

    	messages := []anthropic.MessageParam{
    		anthropic.NewUserMessage(anthropic.NewTextBlock(content)),
    	}

    	toolParams := []anthropic.ToolParam{
    		{
    			Name:        "get_coordinates",
    			Description: anthropic.String("Accepts a place as an address, then returns the latitude and longitude coordinates."),
    			InputSchema: GetCoordinatesInputSchema,
    		},
    	}
    	tools := make([]anthropic.ToolUnionParam, len(toolParams))
    	for i, toolParam := range toolParams {
    		tools[i] = anthropic.ToolUnionParam{OfTool: &toolParam}
    	}

    	for {
    		message, err := client.Messages.New(context.TODO(), anthropic.MessageNewParams{
    			Model:     anthropic.ModelClaudeOpus5_6,
    			MaxTokens: 1024,
    			Messages:  messages,
    			Tools:     tools,
    		})

    		if err != nil {
    			panic(err)
    		}

    		print(color("[assistant]: "))
    		for _, block := range message.Content {
    			switch block := block.AsAny().(type) {
    			case anthropic.TextBlock:
    				println(block.Text)
    				println()
    			case anthropic.ToolUseBlock:
    				inputJSON, _ := json.Marshal(block.Input)
    				println(block.Name + ": " + string(inputJSON))
    				println()
    			}
    		}

    		messages = append(messages, message.ToParam())
    		toolResults := []anthropic.ContentBlockParamUnion{}

    		for _, block := range message.Content {
    			switch variant := block.AsAny().(type) {
    			case anthropic.ToolUseBlock:
    				print(color("[user (" + block.Name + ")]: "))

    				var response interface{}
    				switch block.Name {
    				case "get_coordinates":
    					var input struct {
    						Location string `json:"location"`
    					}

    					err := json.Unmarshal([]byte(variant.JSON.Input.Raw()), &input)
    					if err != nil {
    						panic(err)
    					}

    					response = GetCoordinates(input.Location)
    				}

    				b, err := json.Marshal(response)
    				if err != nil {
    					panic(err)
    				}

    				println(string(b))

    				toolResults = append(toolResults, anthropic.NewToolResultBlock(block.ID, string(b), false))
    			}

    		}
    		if len(toolResults) == 0 {
    			break
    		}
    		messages = append(messages, anthropic.NewUserMessage(toolResults...))
    	}
    }

    type GetCoordinatesInput struct {
    	Location string `json:"location" jsonschema_description:"The location to look up."`
    }

    var GetCoordinatesInputSchema = GenerateSchema[GetCoordinatesInput]()

    type GetCoordinateResponse struct {
    	Long float64 `json:"long"`
    	Lat  float64 `json:"lat"`
    }

    func GetCoordinates(location string) GetCoordinateResponse {
    	return GetCoordinateResponse{
    		Long: -122.4194,
    		Lat:  37.7749,
    	}
    }

    func GenerateSchema[T any]() anthropic.ToolInputSchemaParam {
    	reflector := jsonschema.Reflector{
    		AllowAdditionalProperties: false,
    		DoNotReference:            true,
    	}
    	var v T

    	schema := reflector.Reflect(v)

    	return anthropic.ToolInputSchemaParam{
    		Properties: schema.Properties,
    		Required:   schema.Required,
    	}
    }

    func color(s string) string {
    	return fmt.Sprintf("\033[1;%sm%s\033[0m", "33", s)
    }
    ```
  </Accordion>
</AccordionGroup>

## Request fields

The Anthropic library uses the [`omitzero`](https://tip.golang.org/doc/go1.24#encodingjsonpkgencodingjson) semantics from the Go 1.24+ `encoding/json` release for request fields.

Whether the SDK sends a zero value in the body or query depends on the field:

| Field | Struct tag | Zero value |
| ----- | ----- | ----- |
| Required primitive, such as `int64` or `string`, or required `time.Time` | `api:"required"` without `omitzero` | Sent |
| `param.Opt[T]`, the type of most optional primitives | `omitzero` | Sent only if you set it, as in `anthropic.Int(0)` |
| Map, slice, string enum (such as `Model`), or struct other than `time.Time` | `omitzero` | Left out, even when required |

The SDK doesn’t check that you set required body or query fields, so it sends an unset `MaxTokens` as `0`. The API can accept that value and [return no output](https://platform.claude.com/docs/en/build-with-claude/prompt-caching#pre-warming-the-cache). To set a `param.Opt[T]` field, use a constructor, such as `anthropic.String(string)` or `anthropic.Int(int64)`.

The `param.IsOmitted(any)` function can confirm the presence of any `omitzero` field.

```go
p := anthropic.ExampleParams{
	ID:   "id_xxx",                // required property
	Name: anthropic.String("..."), // optional property

	Point: anthropic.Point{
		X: 0,                // required field will serialize as 0
		Y: anthropic.Int(1), // optional field will serialize as 1
		// ... omitted non-required fields will not be serialized
	},

	Origin: anthropic.Origin{}, // the zero value of [Origin] is considered omitted
}
```

To send `null` instead of a `param.Opt[T]`, use `param.Null[T]()`. To send `null` instead of a struct `T`, use `param.NullStruct[T]()`.

```go
p.Name = param.Null[string]()       // 'null' instead of string
p.Point = param.NullStruct[Point]() // 'null' instead of struct

param.IsNull(p.Name)  // true
param.IsNull(p.Point) // true
```

Request structs contain a `.SetExtraFields(map[string]any)` method that can send non-conforming fields in the request body. Extra fields overwrite any struct fields with a matching key.

<Warning>
  For security reasons, only use `SetExtraFields` with trusted data.
</Warning>

To send a custom value instead of a struct, use the generic function `param.Override` (for example, `param.Override[anthropic.FooParams](12)`).

```go
// In cases where the API specifies a given type,
// but you want to send something else, use [SetExtraFields]:
p.SetExtraFields(map[string]any{
	"x": 0.01, // send "x" as a float instead of int
})

// Send a number instead of an object
custom := param.Override[anthropic.FooParams](12)
```

### Request unions

Unions are represented as a struct with fields prefixed by “Of” for each of its variants. Only one field can be non-zero. The non-zero field is serialized.

Subproperties of the union can be accessed through methods on the union struct. These methods return a pointer to the value, if present.

```go
// Only one field can be non-zero, use param.IsOmitted() to check if a field is set
type AnimalUnionParam struct {
	OfCat *Cat `json:",omitzero,inline"`
	OfDog *Dog `json:",omitzero,inline"`
}

animal := AnimalUnionParam{
	OfCat: &Cat{
		Name: "Whiskers",
		Owner: PersonParam{
			Address: AddressParam{Street: "3333 Coyote Hill Rd", ZipCode: 0},
		},
	},
}

// Mutating a field
if address := animal.GetOwner().GetAddress(); address != nil {
	address.ZipCode = 94304
}
```

### Deserializing parameters

<Note>
  `param.SetJSON` requires SDK v1.20.0 or later.
</Note>

Parameter types (types with `Param` in their names, such as `MessageNewParams` or `ToolUnionParam`) are designed for outgoing requests only. They marshal correctly to JSON but do not fully support round-trip deserialization. If you unmarshal JSON into a parameter struct and marshal it again, the SDK can lose values without an error. These include keys that the struct doesn’t define, unknown variants of most unions, and explicit nulls on fields that aren’t a `param.Opt[T]`.

To rebuild parameters from raw JSON (for example, from a database, middleware, or a previous request) without that loss, make two calls:

1. Call `UnmarshalJSON` to fill the struct’s fields so that your code can read them.
2. Call `param.SetJSON` to attach the raw JSON. For `MessageNewParams`, the SDK then sends that JSON in place of the struct’s body fields, even if you change one.

```go
import (
	// ...
	"github.com/anthropics/anthropic-sdk-go/v2/packages/param"
)

func main() {
	original := anthropic.MessageNewParams{
		Model:     anthropic.ModelClaudeOpus5_6,
		MaxTokens: 1024,
		Messages: []anthropic.MessageParam{
			anthropic.NewUserMessage(anthropic.NewTextBlock("hello")),
		},
		Tools: []anthropic.ToolUnionParam{{
			OfBashTool20250124: &anthropic.ToolBash20250124Param{
				Type: "bash_20250124",
				Name: "bash",
			},
		}},
	}
	// Serialize params (for example, for storage or forwarding)
	b, err := json.Marshal(original)
	if err != nil {
		panic(err)
	}

	// Later, reconstruct params from the stored JSON
	var params anthropic.MessageNewParams
	if err := params.UnmarshalJSON(b); err != nil {
		panic(err)
	}
	param.SetJSON(b, &params)

	// params now marshals to the stored JSON, not to its fields
	b2, _ := json.Marshal(params)
	fmt.Println(string(b) == string(b2)) // true
}
```

For this use case, `param.SetJSON` (available since v1.20.0) is preferred over the more general `param.Override[T](any)` because it doesn’t require spelling out the type parameter and makes the round-trip intent explicit.

To rebuild a value that is itself a union, such as a single `MessageParam` or `ToolUnionParam`, skip step 1. If `UnmarshalJSON` fills a variant, the SDK sends that variant instead of the raw JSON.

## Response objects

All fields in response structs are ordinary value types (not pointers or wrappers). Response structs also include a special `JSON` field containing metadata about each property.

```go
type Animal struct {
	Name   string `json:"name" api:"nullable"`
	Owners int    `json:"owners"`
	Age    int    `json:"age"`
	JSON   struct {
		Name        respjson.Field
		Owners      respjson.Field
		Age         respjson.Field
		ExtraFields map[string]respjson.Field
	} `json:"-"`
}
```

To handle optional data, use the `.Valid()` method on the JSON field. `.Valid()` returns true when the field is present, non-`null`, and was unmarshaled successfully.

If `.Valid()` is false, the corresponding field will be its zero value.

```go
raw := `{"owners": 1, "name": null}`

var res Animal
json.Unmarshal([]byte(raw), &res)

// Accessing regular fields

res.Owners // 1
res.Name   // ""
res.Age    // 0

// Optional field checks

res.JSON.Owners.Valid() // true
res.JSON.Name.Valid()   // false
res.JSON.Age.Valid()    // false

// Raw JSON values

res.JSON.Owners.Raw()                  // "1"
res.JSON.Name.Raw() == "null"          // true
res.JSON.Name.Raw() == respjson.Null   // true
res.JSON.Age.Raw() == ""               // true
res.JSON.Age.Raw() == respjson.Omitted // true
```

These `.JSON` structs also include an `ExtraFields` map containing any properties in the JSON response that were not specified in the struct. This can be useful for API features not yet present in the SDK.

```go
body := res.JSON.ExtraFields["my_unexpected_field"].Raw()
```

### Response unions

In responses, unions are represented by a flattened struct containing all possible fields from each of the object variants. To convert it to a variant, use the `.AsFooVariant()` method or the `.AsAny()` method if present.

If a response value union contains primitive values, primitive fields will be alongside the properties but prefixed with `Of` and feature the tag `json:"...,inline"`.

```go
type AnimalUnion struct {
	// From variants [Dog], [Cat]
	Owner Person `json:"owner"`
	// From variant [Dog]
	DogBreed string `json:"dog_breed"`
	// From variant [Cat]
	CatBreed string `json:"cat_breed"`
	// ...

	JSON struct {
		Owner respjson.Field
		// ...
	} `json:"-"`
}

// If animal variant
if animal.Owner.Address.ZipCode == "" {
	panic("missing zip code")
}

// Switch on the variant
switch variant := animal.AsAny().(type) {
case Dog:
case Cat:
default:
	panic("unexpected type")
}
```

## Error handling

When the API returns a non-success status code, the SDK returns an error with type `*anthropic.Error`. This contains the `StatusCode`, `*http.Request`, and `*http.Response` values of the request, along with the JSON of the error body (much like other response objects in the SDK). The error also includes the `RequestID` from the response headers, which is useful for troubleshooting with Anthropic support.

To handle errors, use the `errors.As` pattern:

```go
_, err := client.Messages.New(context.TODO(), anthropic.MessageNewParams{
	MaxTokens: 1024,
	Messages: []anthropic.MessageParam{
		anthropic.NewUserMessage(anthropic.NewTextBlock("What is a quaternion?")),
	},
	Model: anthropic.ModelClaudeOpus5_6,
})
if err != nil {
	var apierr *anthropic.Error
	if errors.As(err, &apierr) {
		println("Request ID:", apierr.RequestID)
		println(string(apierr.DumpRequest(true)))  // Prints the serialized HTTP request
		println(string(apierr.DumpResponse(true))) // Prints the serialized HTTP response
	}
	panic(err.Error()) // For an error status, the text includes the status code and any request ID
}
```

To branch on the error code and the HTTP status, see [Handle errors](https://platform.claude.com/docs/en/api/handle-errors).

Errors that don’t come from the API have other types. For example, if the SDK can’t connect, use `errors.As` to find a `*url.Error`, which might wrap a `*net.OpError`.

## Retries

By default, the SDK retries certain errors up to two times (three attempts in all). It retries [some create methods](https://platform.claude.com/docs/en/cli-sdks-libraries/sdks/go#retries-for-create-methods) in fewer cases.

For most methods, such as `client.Messages.New()`, the SDK retries connection errors, timeouts, 408 Request Timeout, 409 Conflict, 429 Too Many Requests, and 5xx server errors.

For these methods, if a response has an `x-should-retry` header (`true` or `false`), the SDK follows it instead of the status. Between attempts, the SDK waits as long as the `retry-after` header says, or it uses a short exponential backoff.

Use `option.WithMaxRetries()` to configure or disable retries:

```go
// Configure the default for all requests:
client := anthropic.NewClient(
	option.WithMaxRetries(0), // default is 2
)

// Override per-request:
// ...
	client.Messages.New(
		context.TODO(),
		anthropic.MessageNewParams{
			MaxTokens: 1024,
			Messages: []anthropic.MessageParam{
				anthropic.NewUserMessage(anthropic.NewTextBlock("What is a quaternion?")),
			},
			Model: anthropic.ModelClaudeOpus5_6,
		},
		option.WithMaxRetries(5),
	)
```

### Retries for create methods

To avoid duplicate resources, the SDK retries some create methods, such as `client.Beta.Agents.New()`, in only two cases:

* The API returns a 429 Too Many Requests response.
* The SDK can’t connect to the API, so it never sends the request.

In both cases, the API hasn’t processed the request, so a retry can’t create a second resource.

These methods return any other error without a retry even if the response has `x-should-retry: true`. The API might have created the resource if a server error occurred or if the connection dropped or timed out after the SDK sent the request. Check whether the resource exists before you call the method again.

## Timeouts

By default, these limits apply to each attempt at a request:

* **Non-streaming Messages requests:** The attempt times out after 10 minutes.
* **All requests to the Claude API:** The default HTTP client waits at most 10 minutes for the response headers.

Neither limit caps the total length of a stream. To limit a whole call, pass a context that has a timeout.

Note that if a request is [retried](https://platform.claude.com/docs/en/cli-sdks-libraries/sdks/go#retries), the context timeout does not start over. To set a per-retry timeout, use `option.WithRequestTimeout()`.

```go
// This sets the timeout for the request, including all the retries.
ctx, cancel := context.WithTimeout(context.Background(), 5*time.Minute)
defer cancel()
// ...
	client.Messages.New(
		ctx,
		anthropic.MessageNewParams{
			MaxTokens: 1024,
			Messages: []anthropic.MessageParam{
				anthropic.NewUserMessage(anthropic.NewTextBlock("What is a quaternion?")),
			},
			Model: anthropic.ModelClaudeOpus5_6,
		},
		// This sets the per-retry timeout
		option.WithRequestTimeout(20*time.Second),
	)
```

By default, a stream that has started fails after 5 minutes with no data. To change that limit, pass `option.WithStreamIdleTimeout()` to the client or the request (`0` for no limit).

## Long requests

<Warning>
  Consider using the streaming Messages API for longer-running requests.
</Warning>

Avoid setting a large `MaxTokens` value without using streaming as some networks might drop idle connections after a certain period of time, which can cause the request to fail or [time out](https://platform.claude.com/docs/en/cli-sdks-libraries/sdks/go#timeouts) without receiving a response from Anthropic.

The SDK uses `MaxTokens` to estimate how long a non-streaming Messages request could take. If the estimate is over 10 minutes, the SDK doesn’t send the request. It returns the error `streaming is required for operations that may take longer than 10 minutes`. To avoid the error, do either of the following:

* **Stream the response (recommended):** Call `client.Messages.NewStreaming()`.
* **Set a request timeout:** Pass [`option.WithRequestTimeout()`](https://platform.claude.com/docs/en/cli-sdks-libraries/sdks/go#timeouts) directly to the client or the request. Any non-zero value prevents the error, so choose one that’s long enough for the response. A timeout on the context doesn’t prevent it. An idle connection can still drop.

If you set a timeout, the default HTTP client still waits at most 10 minutes for the response headers. To wait longer, also pass your own client, such as `&http.Client{}`, with `option.WithHTTPClient()`.

## File uploads

Request parameters that correspond to file uploads in multipart requests are typed as `io.Reader`. The SDK sends the reader’s contents as a multipart form part with these values:

* **File name:** Empty, unless the reader has a `Filename()` or `Name()` method. A file that `os.Open()` returns has `Name()`, and the SDK sends the part of its path after the last `/`.
* **Content type:** `application/octet-stream`, unless the reader has a `ContentType()` method.

To set both yourself, wrap the reader with the `anthropic.File()` helper, which takes the reader, a file name, and a content type:

```go
// A file from the filesystem
file, err := os.Open("/path/to/file.json")
if err != nil {
	panic(err)
}
defer file.Close()
fileMetadata, err := client.Files.Upload(context.TODO(), anthropic.FileUploadParams{
	File: anthropic.File(file, "custom-name.json", "application/json"),
})
if err != nil {
	panic(err)
}
fmt.Println(fileMetadata.ID)

// A file from a string
fileMetadata, err = client.Files.Upload(context.TODO(), anthropic.FileUploadParams{
	File: anthropic.File(strings.NewReader("my file contents"), "custom-name.json", "application/json"),
})
if err != nil {
	panic(err)
}
fmt.Println(fileMetadata.ID)
```

## Pagination

This library provides some conveniences for working with paginated list endpoints.

You can use `.ListAutoPaging()` methods to iterate through items across all pages:

```go
iter := client.Messages.Batches.ListAutoPaging(context.TODO(), anthropic.MessageBatchListParams{
	Limit: anthropic.Int(20),
})
// Automatically fetches more pages as needed.
for iter.Next() {
	messageBatch := iter.Current()
	fmt.Println(messageBatch.ID)
}
if err := iter.Err(); err != nil {
	panic(err.Error())
}
```

Or you can use simple `.List()` methods to fetch a single page and receive a standard response object with additional helper methods such as `.GetNextPage()`:

```go
page, err := client.Messages.Batches.List(context.TODO(), anthropic.MessageBatchListParams{
	Limit: anthropic.Int(20),
})
for page != nil {
	for _, batch := range page.Data {
		fmt.Println(batch.ID)
	}
	page, err = page.GetNextPage()
}
if err != nil {
	panic(err.Error())
}
```

## RequestOptions

This library uses the functional options pattern. Functions defined in the `option` package return a `RequestOption`, which is a closure that mutates a `RequestConfig`. These options can be supplied to the client or at individual requests. For example:

```go
client := anthropic.NewClient(
	// Adds a header to every request made by the client
	option.WithHeader("X-Some-Header", "custom_header_info"),
)

client.Messages.New(context.TODO(), // ...,
	// Override the header
	option.WithHeader("X-Some-Header", "some_other_custom_header_info"),
	// Add an undocumented field to the request body, using sjson syntax
	option.WithJSONSet("some.json.path", map[string]string{"my": "object"}),
)
```

The request option `option.WithDebugLog(nil)` might be helpful while debugging.

See the [full list of request options](https://pkg.go.dev/github.com/anthropics/anthropic-sdk-go/v2/option).

## HTTP client customization

For request middleware (`option.WithMiddleware`) and replacing the default `http.Client` (`option.WithHTTPClient`), see [SDK middleware](https://platform.claude.com/docs/en/cli-sdks-libraries/middleware).

## Platform integrations

<Note>
  For detailed platform setup guides with code examples, see:

  * [Amazon Bedrock (`bedrock-mantle`)](https://platform.claude.com/docs/en/build-with-claude/claude-in-amazon-bedrock)
  * [Amazon Bedrock (`bedrock-runtime`)](https://platform.claude.com/docs/en/build-with-claude/claude-on-amazon-bedrock-legacy)
  * [Claude Platform on AWS](https://platform.claude.com/docs/en/build-with-claude/claude-platform-on-aws)
  * [Claude Models on Google Cloud (Google managed)](https://platform.claude.com/docs/en/build-with-claude/claude-models-on-google-cloud/google-managed)
  * [Microsoft Foundry](https://platform.claude.com/docs/en/build-with-claude/claude-in-microsoft-foundry)

  See also [Claude Models on Google Cloud (Anthropic managed)](https://platform.claude.com/docs/en/build-with-claude/claude-models-on-google-cloud/anthropic-managed).
</Note>

The Go SDK supports the following platforms:

* **Claude Models on Google Cloud (Google managed):** `import "github.com/anthropics/anthropic-sdk-go/v2/vertex"`. Use `vertex.WithGoogleAuth(ctx, region, projectID)` or `vertex.WithCredentials(ctx, region, projectID, creds)`.

* **Bedrock:** `import "github.com/anthropics/anthropic-sdk-go/v2/bedrock"`. What you use depends on the endpoint:

  * **`bedrock-mantle`:** `bedrock.NewMantleClient`. It streams over SSE.
  * **`bedrock-runtime`:** `bedrock.WithLoadDefaultConfig(ctx)` or `bedrock.WithConfig(cfg)`, for the `InvokeModel` API.

* **Claude Platform on AWS:** `import anthropicaws "github.com/anthropics/anthropic-sdk-go/v2/aws"`. Use `anthropicaws.NewClient(ctx, cfg)` with an `anthropicaws.ClientConfig` value to construct a client; set `WorkspaceID` on the config or the `ANTHROPIC_AWS_WORKSPACE_ID` environment variable. The `anthropicaws` import alias avoids a name collision with `github.com/aws/aws-sdk-go-v2/aws` when both are imported. Available in beta.

* **Foundry:** `import "github.com/anthropics/anthropic-sdk-go/v2/foundry"`. Use `foundry.NewClient(cfg)` with a `foundry.ClientConfig` value to construct a client; set `APIKey` (or `AzureADTokenProvider` for Microsoft Entra ID) and `Resource` on the config, or the `ANTHROPIC_FOUNDRY_API_KEY` and `ANTHROPIC_FOUNDRY_RESOURCE` environment variables.

The Go SDK also supports Claude Models on Google Cloud (Anthropic managed) through the `github.com/anthropics/anthropic-sdk-go/v2/googlecloud` package. To construct a client, call `googlecloud.NewClient(ctx, cfg)` with a `googlecloud.ClientConfig` value. This client is in beta. Set `WorkspaceID` on the config or set the `ANTHROPIC_GOOGLE_CLOUD_WORKSPACE_ID` environment variable. See [Project, location, and workspace resolution](https://platform.claude.com/docs/en/build-with-claude/claude-models-on-google-cloud/anthropic-managed#project-location-and-workspace-resolution) for how the client resolves the workspace ID.

## Advanced usage

### Accessing raw response data (for example, response headers)

You can access the raw HTTP response data by using the `option.WithResponseInto()` request option. This is useful when you need to examine response headers, status codes, or other details.

```go
// Create a variable to store the HTTP response
var response *http.Response
message, err := client.Messages.New(
	context.TODO(),
	anthropic.MessageNewParams{
		MaxTokens: 1024,
		Messages: []anthropic.MessageParam{
			anthropic.NewUserMessage(anthropic.NewTextBlock("What is a quaternion?")),
		},
		Model: anthropic.ModelClaudeOpus5_6,
	},
	option.WithResponseInto(&response),
)
if err != nil {
	// handle error
}
fmt.Printf("%+v\n", message.Content)

fmt.Printf("Status Code: %d\n", response.StatusCode)
fmt.Printf("Headers: %+#v\n", response.Header)
```

### OpenTelemetry tracing

When your application registers an OpenTelemetry tracer provider, the SDK emits a span for each request that it sends. To send the spans to your observability platform, see [Set up OpenTelemetry with the Anthropic SDK](https://platform.claude.com/docs/en/manage-claude/opentelemetry/sdk).

### Making custom/undocumented requests

This library is typed for convenient access to the documented API. If you need to access undocumented endpoints, parameters, or response properties, the library can still be used.

#### Undocumented endpoints

To make requests to undocumented endpoints, you can use `client.Get`, `client.Post`, and other HTTP verbs. `RequestOptions` on the client, such as retries, are respected when making these requests.

```go
var (
	// params can be an io.Reader, a []byte, an encoding/json serializable object,
	// or a "...Params" struct defined in this library.
	params map[string]any

	// result can be an []byte, *http.Response, a encoding/json deserializable object,
	// or a model defined in this library.
	result *http.Response
)
err := client.Post(context.Background(), "/unspecified", params, &result)
if err != nil {
	// ...
}
```

#### Undocumented request parameters

To send an undocumented parameter, use `option.WithQuery()` for the query string or `option.WithJSONSet()` for a JSON body. For the body, you can also call `SetExtraFields` on the params struct (see [Request fields](https://platform.claude.com/docs/en/cli-sdks-libraries/sdks/go#request-fields)). This example, which uses made-up `Foo` types, sets a nested body field with an [sjson path](https://github.com/tidwall/sjson):

```go
params := FooNewParams{
	ID: "id_xxxx",
	Data: FooNewParamsData{
		FirstName: anthropic.String("John"),
	},
}
client.Foo.New(context.Background(), params, option.WithJSONSet("data.last_name", "Doe"))
```

#### Undocumented response properties

To access undocumented response properties, read the raw JSON as a string. In these calls, `message` is a response struct, such as the result of `client.Messages.New()`:

* **A property that the struct doesn’t define:** Call `message.JSON.ExtraFields["my_field"].Raw()`. `ExtraFields` is a `map[string]respjson.Field`.
* **A property that the struct defines:** Call `Raw()` on its `JSON` entry, as in `message.JSON.ID.Raw()`.
* **The whole response:** Call `message.RawJSON()`.

## Semantic versioning

This package generally follows [SemVer](https://semver.org/spec/v2.0.0.html) conventions, though certain backward-incompatible changes may be released as minor versions:

1. Changes to library internals that are technically public but not intended or documented for external use.
2. Changes that aren’t expected to impact the vast majority of users in practice.

Backward compatibility is taken seriously to ensure you can rely on a smooth upgrade experience.

Every request to the Claude API uses an API version. With this SDK, your requests use the API version that was current when your SDK’s major version was released, so you move to a new API version by upgrading to a new major version. Version 2.0.0 is the first to use `2026-10-21`. Its module path is `github.com/anthropics/anthropic-sdk-go/v2`. See [Migrating to API version 2026-10-21](https://platform.claude.com/docs/en/api/migration-2026-10-21#upgrade) for how to upgrade.

Your feedback is welcome; open an [issue](https://github.com/anthropics/anthropic-sdk-go/issues) with questions, bugs, or suggestions.

## Additional resources

* [GitHub repository](https://github.com/anthropics/anthropic-sdk-go)
* [Go package documentation](https://pkg.go.dev/github.com/anthropics/anthropic-sdk-go/v2)
* [Go API Reference](https://platform.claude.com/docs/en/api/go)
* [Streaming Messages](https://platform.claude.com/docs/en/build-with-claude/streaming)