---
title: Java SDK
url: https://platform.claude.com/docs/en/cli-sdks-libraries/sdks/java
description: Install and configure the Anthropic Java SDK with builder patterns and async support
---

The Anthropic Java SDK provides convenient access to the Claude API from applications written in Java. It uses the builder pattern for creating requests and supports both synchronous and asynchronous operations.

<Info>
  This page covers what’s specific to the Java SDK. To use Claude’s features, such as tools and structured outputs, see the guides in the [Features overview](https://platform.claude.com/docs/en/build-with-claude/overview). For every API method and parameter, see the [Java API Reference](https://platform.claude.com/docs/en/api/java).
</Info>

## Installation

<Tabs>
  <Tab title="Gradle">
    ```kotlin
    implementation("com.anthropic:anthropic-java:3.27.0")
    ```
  </Tab>

  <Tab title="Maven">
    ```xml
    <dependency>
        <groupId>com.anthropic</groupId>
        <artifactId>anthropic-java</artifactId>
        <version>3.27.0</version>
    </dependency>
    ```
  </Tab>
</Tabs>

### Add-ons

Cloud platform integrations and the client-side MCP helpers ship as separate add-on artifacts. Install an add-on alongside `anthropic-java`, which provides `AnthropicOkHttpClient`. Use the same version for both. This example adds the client-side MCP helpers:

<Tabs>
  <Tab title="Gradle">
    ```kotlin
    implementation("com.anthropic:anthropic-java:3.27.0")
    implementation("com.anthropic:anthropic-java-mcp:3.27.0")
    ```
  </Tab>

  <Tab title="Maven">
    ```xml
    <dependency>
        <groupId>com.anthropic</groupId>
        <artifactId>anthropic-java</artifactId>
        <version>3.27.0</version>
    </dependency>
    <dependency>
        <groupId>com.anthropic</groupId>
        <artifactId>anthropic-java-mcp</artifactId>
        <version>3.27.0</version>
    </dependency>
    ```
  </Tab>
</Tabs>

For another add-on, replace `anthropic-java-mcp` with its artifact name. [Platform integrations](https://platform.claude.com/docs/en/cli-sdks-libraries/sdks/java#platform-integrations) lists the artifact for each cloud platform. [Client-side MCP helpers](https://platform.claude.com/docs/en/agents-and-tools/mcp-connector#client-side-mcp-helpers) covers `anthropic-java-mcp` and the Java version it requires.

## Requirements

This library requires Java 8 or later.

<Note>
  The SDK supports Java 8 and later. Code examples in this documentation are written as [JDK 25 compact source files](https://openjdk.org/jeps/512), using a bare `void main()` entry point and `IO.println()` for output. The API calls themselves are identical on every supported JDK; to compile an example on an earlier version, replace `IO.println(...)` with `System.out.println(...)` and place the body inside `public static void main(String[] args)` within a class.
</Note>

## Quick start

```java
import com.anthropic.client.AnthropicClient;
import com.anthropic.client.okhttp.AnthropicOkHttpClient;
import com.anthropic.models.messages.Message;
import com.anthropic.models.messages.MessageCreateParams;
import com.anthropic.models.messages.Model;

// Configures using the `anthropic.apiKey`, `anthropic.authToken`, and `anthropic.baseUrl` system properties
// Or configures using the `ANTHROPIC_API_KEY`, `ANTHROPIC_AUTH_TOKEN`, and `ANTHROPIC_BASE_URL` environment variables
AnthropicClient client = AnthropicOkHttpClient.fromEnv();

MessageCreateParams params = MessageCreateParams.builder()
    .maxTokens(1024L)
    .addUserMessage("Hello, Claude")
    .model(Model.CLAUDE_OPUS_5_6)
    .build();

Message message = client.messages().create(params);

message.content().forEach(contentBlock ->
    contentBlock.text().ifPresent(textBlock -> IO.println(textBlock.text())));
```

## Client configuration

### API key setup

Configure the client using system properties or environment variables:

```java
import com.anthropic.client.AnthropicClient;
import com.anthropic.client.okhttp.AnthropicOkHttpClient;

// Configures using the `anthropic.apiKey`, `anthropic.authToken`, and `anthropic.baseUrl` system properties
// Or configures using the `ANTHROPIC_API_KEY`, `ANTHROPIC_AUTH_TOKEN`, and `ANTHROPIC_BASE_URL` environment variables
AnthropicClient client = AnthropicOkHttpClient.fromEnv();
```

Or configure manually:

```java
import com.anthropic.client.AnthropicClient;
import com.anthropic.client.okhttp.AnthropicOkHttpClient;

AnthropicClient client = AnthropicOkHttpClient.builder()
    .apiKey("my-anthropic-api-key")
    .build();
```

Or use a combination of both approaches:

```java
import com.anthropic.client.AnthropicClient;
import com.anthropic.client.okhttp.AnthropicOkHttpClient;

AnthropicClient client = AnthropicOkHttpClient.builder()
    // Configures using system properties or environment variables
    .fromEnv()
    .apiKey("my-anthropic-api-key")
    .build();
```

For authentication options, including Workload Identity Federation, see [Authentication](https://platform.claude.com/docs/en/manage-claude/authentication). If your API key is a [personal or service account key](https://platform.claude.com/docs/en/manage-claude/api-keys#key-types) scoped to the organization, set the workspace ID in the `anthropic-workspace-id` request header. For this SDK’s per-request option, see [Select a workspace](https://platform.claude.com/docs/en/manage-claude/api-keys#select-a-workspace) on the Developer API keys page.

### Configuration options

The options in this table set the credential and the base URL. Other sections cover more options, such as [request timeouts](https://platform.claude.com/docs/en/cli-sdks-libraries/sdks/java#timeouts) and [retry settings](https://platform.claude.com/docs/en/cli-sdks-libraries/sdks/java#retries).

| Builder method | System property | Environment variable | Default value |
| ----- | ----- | ----- | ----- |
| `apiKey()` | `anthropic.apiKey` | `ANTHROPIC_API_KEY` | None |
| `authToken()` | `anthropic.authToken` | `ANTHROPIC_AUTH_TOKEN` | None |
| `baseUrl()` | `anthropic.baseUrl` | `ANTHROPIC_BASE_URL` | `"https://api.anthropic.com"` |

Each system property takes precedence over the environment variable in the same row. If you set a credential outside your code, use its environment variable instead of the `-D` flag. Other users of the same computer might be able to read the command line.

To call the API, the client needs a credential. Without one, the API returns a 401 error. `fromEnv()` can find one from a [CLI sign-in](https://platform.claude.com/docs/en/cli-sdks-libraries/cli/authentication) or [Workload Identity Federation](https://platform.claude.com/docs/en/manage-claude/workload-identity-federation), so you don’t have to set one with these options.

To pass a credential yourself, give `authToken()` an access token, such as one that federation issues, or give `apiKey()` a [Developer API key](https://platform.claude.com/docs/en/manage-claude/api-keys). For which source wins, see the SDK’s [credential precedence](https://platform.claude.com/docs/en/manage-claude/wif-reference#credential-precedence).

<Tip>
  Don’t create more than one client in the same application. Each client has a connection pool and thread pools, which are more efficient to share between requests.
</Tip>

### Modifying configuration

To temporarily use a modified client configuration while reusing the same connection and thread pools, call `withOptions()` on any client or service:

```java
import com.anthropic.client.AnthropicClient;
import com.anthropic.client.okhttp.AnthropicOkHttpClient;

AnthropicClient client = AnthropicOkHttpClient.fromEnv();

AnthropicClient clientWithOptions = client.withOptions(optionsBuilder -> {
    optionsBuilder.baseUrl("https://example.com");
    optionsBuilder.maxRetries(42);
});
```

The `withOptions()` method does not affect the original client or service.

## Async usage

The default client is synchronous. To switch to asynchronous execution, call the `async()` method:

```java
import com.anthropic.client.AnthropicClient;
import com.anthropic.client.okhttp.AnthropicOkHttpClient;
import com.anthropic.models.messages.Message;
import com.anthropic.models.messages.MessageCreateParams;
import com.anthropic.models.messages.Model;
import java.util.concurrent.CompletableFuture;

AnthropicClient client = AnthropicOkHttpClient.fromEnv();

MessageCreateParams params = MessageCreateParams.builder()
    .maxTokens(1024L)
    .addUserMessage("Hello, Claude")
    .model(Model.CLAUDE_OPUS_5_6)
    .build();

CompletableFuture<Message> message = client.async().messages().create(params);
```

Or create an asynchronous client from the beginning:

```java
import com.anthropic.client.AnthropicClientAsync;
import com.anthropic.client.okhttp.AnthropicOkHttpClientAsync;
import com.anthropic.models.messages.Message;
import com.anthropic.models.messages.MessageCreateParams;
import com.anthropic.models.messages.Model;
import java.util.concurrent.CompletableFuture;

AnthropicClientAsync client = AnthropicOkHttpClientAsync.fromEnv();

MessageCreateParams params = MessageCreateParams.builder()
    .maxTokens(1024L)
    .addUserMessage("Hello, Claude")
    .model(Model.CLAUDE_OPUS_5_6)
    .build();

CompletableFuture<Message> message = client.messages().create(params);
```

The asynchronous client supports the same options as the synchronous one, except most methods return `CompletableFuture`s.

On Java 9 or later, canceling a call’s future also aborts its HTTP request and stops any retries.

### Choose where async callbacks run

Each client has a completion executor, which starts async requests and processes their responses. When a call completes, that executor also runs the callbacks that you chained onto its future with methods such as `thenApply`. A callback that you add after the future has completed runs on the thread that adds it. Methods with an `Async` suffix, such as `thenApplyAsync`, don’t use the completion executor. Handlers for [async streams](https://platform.claude.com/docs/en/cli-sdks-libraries/sdks/java#asynchronous-streaming) run on the `streamHandlerExecutor` instead.

By default, the completion executor has up to 64 threads. When all 64 are busy, for example with callbacks that block, work runs on the thread that submits it. That can block the thread that made the call or one of the HTTP client’s threads.

If your callbacks block, for example to query a database, pass your own executor with the `completionExecutor` method, available in the [latest version of the Java SDK](https://platform.claude.com/docs/en/cli-sdks-libraries/sdks/java#installation):

```java
import com.anthropic.client.AnthropicClientAsync;
import com.anthropic.client.okhttp.AnthropicOkHttpClientAsync;
import java.util.concurrent.Executors;

AnthropicClientAsync client = AnthropicOkHttpClientAsync.builder()
    .fromEnv()
    .completionExecutor(Executors.newVirtualThreadPerTaskExecutor())
    .build();
```

Virtual threads require Java 21 or later. On earlier versions, use `Executors.newCachedThreadPool()`.

Don’t pass the same bounded executor to `completionExecutor` and `streamHandlerExecutor`. Each async stream holds a `streamHandlerExecutor` thread until it ends, so a few streams could take every thread and delay all other async calls.

If your executor is an `ExecutorService`, closing the client shuts it down. Don’t share that executor with other clients or with the rest of your application.

Wait for async calls to finish before you close the client. Otherwise, a call can fail with `RejectedExecutionException`.

## Streaming

The SDK defines methods that return response “chunk” streams, where each chunk can be individually processed as soon as it arrives instead of waiting on the full response.

### Synchronous streaming

These streaming methods return `StreamResponse` for synchronous clients:

```java
import com.anthropic.core.http.StreamResponse;
import com.anthropic.models.messages.RawMessageStreamEvent;

try (StreamResponse<RawMessageStreamEvent> streamResponse = client.messages().createStreaming(params)) {
    streamResponse.stream().forEach(chunk -> {
        IO.println(chunk);
    });
    IO.println("No more chunks!");
}
```

### Asynchronous streaming

For asynchronous clients, the method returns `AsyncStreamResponse`:

```java
import com.anthropic.core.http.AsyncStreamResponse;
import com.anthropic.models.messages.RawMessageStreamEvent;
import java.util.Optional;

client.async().messages().createStreaming(params).subscribe(chunk -> {
    IO.println(chunk);
});

// If you need to handle errors or completion of the stream
client.async().messages().createStreaming(params).subscribe(new AsyncStreamResponse.Handler<>() {
    @Override
    public void onNext(RawMessageStreamEvent chunk) {
        IO.println(chunk);
    }

    @Override
    public void onComplete(Optional<Throwable> error) {
        if (error.isPresent()) {
            IO.println("Something went wrong!");
            throw new RuntimeException(error.get());
        } else {
            IO.println("No more chunks!");
        }
    }
});

// Or use futures
client.async().messages().createStreaming(params)
    .subscribe(chunk -> {
        IO.println(chunk);
    })
    .onCompleteFuture()
    .whenComplete((unused, error) -> {
        if (error != null) {
            IO.println("Something went wrong!");
            throw new RuntimeException(error);
        } else {
            IO.println("No more chunks!");
        }
    });
```

Async streaming uses a dedicated per-client cached thread pool `Executor` to stream without blocking the current thread. To use a different `Executor`:

```java
import java.util.concurrent.Executor;
import java.util.concurrent.Executors;

Executor executor = Executors.newFixedThreadPool(4);
client.async().messages().createStreaming(params).subscribe(
    chunk -> IO.println(chunk), executor
);
```

Or configure the client globally using the `streamHandlerExecutor` method:

```java
import com.anthropic.client.AnthropicClient;
import com.anthropic.client.okhttp.AnthropicOkHttpClient;
import java.util.concurrent.Executors;

AnthropicClient client = AnthropicOkHttpClient.builder()
    .fromEnv()
    .streamHandlerExecutor(Executors.newFixedThreadPool(4))
    .build();
```

### Streaming with message accumulator

A `MessageAccumulator` can record the stream of events in the response as they are processed and accumulate a `Message` object similar to what would have been returned by the non-streaming API.

For a synchronous response, add a `Stream.peek()` call to the stream pipeline to accumulate each event:

```java
import com.anthropic.core.http.StreamResponse;
import com.anthropic.helpers.MessageAccumulator;
import com.anthropic.models.messages.Message;
import com.anthropic.models.messages.RawMessageStreamEvent;

MessageAccumulator messageAccumulator = MessageAccumulator.create();

try (StreamResponse<RawMessageStreamEvent> streamResponse =
         client.messages().createStreaming(createParams)) {
    streamResponse.stream()
        .peek(messageAccumulator::accumulate)
        .flatMap(event -> event.contentBlockDelta().stream())
        .flatMap(deltaEvent -> deltaEvent.delta().text().stream())
        .forEach(textDelta -> IO.print(textDelta.text()));
}

Message message = messageAccumulator.message();
```

For an asynchronous response, add the `MessageAccumulator` to the `subscribe()` call:

```java
import com.anthropic.helpers.MessageAccumulator;
import com.anthropic.models.messages.Message;

MessageAccumulator messageAccumulator = MessageAccumulator.create();

client.async().messages()
    .createStreaming(createParams)
    .subscribe(event -> messageAccumulator.accumulate(event).contentBlockDelta().stream()
        .flatMap(deltaEvent -> deltaEvent.delta().text().stream())
        .forEach(textDelta -> IO.print(textDelta.text())))
    .onCompleteFuture()
    .join();

Message message = messageAccumulator.message();
```

A `BetaMessageAccumulator` is also available for the accumulation of a `BetaMessage` object. It is used in the same manner as the `MessageAccumulator`.

## Structured outputs

For a first example, see [Structured outputs](https://platform.claude.com/docs/en/build-with-claude/structured-outputs). For more options, see [Java SDK helpers](https://platform.claude.com/docs/en/build-with-claude/structured-outputs/sdk-helpers#java).

## Tool use

[Tool use with Claude](https://platform.claude.com/docs/en/agents-and-tools/tool-use/overview) lets you integrate external tools and functions directly into the AI model’s responses. Instead of producing plain text, the model can output instructions (with parameters) for calling a tool or function when appropriate. You define JSON schemas for tools, and the model uses the schemas to determine when and how to use these tools.

The tool use feature supports a “strict” mode that makes the JSON output from the AI model follow the JSON schema you provide in the input parameters.

The SDK can derive a tool and its parameters automatically from the structure of an arbitrary Java class: the class’s name (converted to snake case) provides the tool name, and the class’s fields define the tool’s parameters.

<Note>
  Declare your tool classes as top-level classes or `static` nested classes. This requirement comes from the Jackson Databind library (`com.fasterxml.jackson.databind`), which the SDK uses to deserialize tool inputs into your class instances and cannot instantiate non-static inner classes.
</Note>

### Defining tools with annotations

```java
import com.fasterxml.jackson.annotation.JsonClassDescription;
import com.fasterxml.jackson.annotation.JsonPropertyDescription;

enum Unit {
    CELSIUS,
    FAHRENHEIT;

    public String toString() {
        return switch (this) {
            case CELSIUS -> "C";
            case FAHRENHEIT -> "F";
        };
    }

    public double fromKelvin(double temperatureK) {
        return switch (this) {
            case CELSIUS -> temperatureK - 273.15;
            case FAHRENHEIT -> (temperatureK - 273.15) * 1.8 + 32.0;
        };
    }
}

@JsonClassDescription("Get the weather in a given location")
static class GetWeather {

    @JsonPropertyDescription("The city and state, e.g. San Francisco, CA")
    public String location;

    @JsonPropertyDescription("The unit of temperature")
    public Unit unit;

    public Weather execute() {
        double temperatureK = switch (location) {
            case "San Francisco, CA" -> 300.0;
            case "New York, NY" -> 310.0;
            case "Dallas, TX" -> 305.0;
            default -> 295;
        };
        return new Weather(String.format("%.0f%s", unit.fromKelvin(temperatureK), unit));
    }
}

static class Weather {

    public String temperature;

    public Weather(String temperature) {
        this.temperature = temperature;
    }
}
```

### Calling tools

After you define your tool classes, add them to the message parameters using `MessageCreateParams.Builder.addTool(Class<T>)` and then call them if requested to do so in the AI model’s response. `BetaToolUseBlock.input(Class<T>)` can be used to parse a tool’s parameters in JSON form to an instance of your tool-defining class.

After calling the tool, use `BetaToolResultBlockParam.Builder.contentAsJson(Object)` to pass the tool’s result back to the AI model:

```java
import com.anthropic.client.AnthropicClient;
import com.anthropic.client.okhttp.AnthropicOkHttpClient;
import com.anthropic.models.beta.messages.*;
import com.anthropic.models.messages.Model;
import java.util.List;

AnthropicClient client = AnthropicOkHttpClient.fromEnv();

MessageCreateParams.Builder createParamsBuilder = MessageCreateParams.builder()
    .model(Model.CLAUDE_OPUS_5_6)
    .maxTokens(2048)
    .addTool(GetWeather.class)
    .addUserMessage("What's the temperature in New York?");

BetaMessage response = client.beta().messages().create(createParamsBuilder.build());

// Claude can ask for more tools after it gets tool results, so keep looping.
while (response.stopReason().map(BetaStopReason.TOOL_USE::equals).orElse(false)) {
    List<BetaContentBlockParam> toolResults = response.content().stream()
        .flatMap(contentBlock -> contentBlock.toolUse().stream())
        .map(toolUseBlock -> BetaContentBlockParam.ofToolResult(BetaToolResultBlockParam.builder()
            .toolUseId(toolUseBlock.id())
            .contentAsJson(callTool(toolUseBlock))
            .build()))
        .toList();

    createParamsBuilder
        // Add Claude's response unchanged, including any thinking blocks.
        .addMessage(response)
        // Add one user message with one tool_result per tool_use block.
        .addUserMessageOfContentBlockParams(toolResults);

    response = client.beta().messages().create(createParamsBuilder.build());
}

response.content().stream()
    .flatMap(contentBlock -> contentBlock.text().stream())
    .forEach(textBlock -> IO.println(textBlock.text()));

private static Object callTool(BetaToolUseBlock toolUseBlock) {
    if (!"get_weather".equals(toolUseBlock.name())) {
        throw new IllegalArgumentException("Unknown tool: " + toolUseBlock.name());
    }

    GetWeather tool = toolUseBlock.input(GetWeather.class);
    return tool != null ? tool.execute() : new Weather("unknown");
}
```

If you don’t need custom control over tool execution, use the SDK’s tool runner, which runs your tools and sends the results for you. See [Tool runner (SDK)](https://platform.claude.com/docs/en/agents-and-tools/tool-use/tool-runner).

### Tool name conversion

Each tool’s name comes from the simple name of your tool class. Claude’s tool calls carry this name, and `toolUseBlock.name()` returns it. The SDK converts camel case to snake case, so `GetWeather` becomes `get_weather`. Every letter becomes lowercase. The characters around each uppercase letter decide whether an underscore goes before it:

* After a lowercase letter, the SDK adds one: `ParseJSON` becomes `parse_json`.
* After an uppercase letter and before a lowercase letter, it adds one: `MyJSONParser` becomes `my_json_parser`.
* In all other cases, such as after a digit, it adds none: `S3Upload` becomes `s3upload`.

To use a different name, annotate the class with `@JsonTypeName`. The SDK uses that value as written.

### Local tool JSON schema validation

The builder of the beta `MessageCreateParams` class has an `addTool()` method that takes a tool class. By default, it checks the JSON schema that the SDK derives from the class. It throws an `IllegalArgumentException` for anything that the check doesn’t allow, such as `minimum` or a `Map` field. The check is close to the API’s [supported subset of JSON Schema](https://platform.claude.com/docs/en/build-with-claude/structured-outputs/schema-rules#json-schema-limitations), but it isn’t the same. For example, it rejects `pattern` and `default`. To leave the check to the API for one tool, also pass `JsonSchemaLocalValidation.NO`:

```java
import com.anthropic.core.JsonSchemaLocalValidation;
import com.anthropic.models.beta.messages.MessageCreateParams;
import com.anthropic.models.messages.Model;

MessageCreateParams.Builder createParamsBuilder = MessageCreateParams.builder()
    .model(Model.CLAUDE_OPUS_5_6)
    .maxTokens(2048)
    .addTool(GetWeather.class, JsonSchemaLocalValidation.NO)
    .addUserMessage("What's the temperature in New York?");
```

### Annotating tool classes

You can use annotations to add further information about tools to the JSON schemas:

* `@JsonClassDescription` - Add a description to a tool class detailing when and how to use that tool.
* `@JsonTypeName` - Set the tool name to something other than the simple name of the class converted to snake case.
* `@JsonPropertyDescription` - Add a detailed description to a tool parameter.
* `@JsonIgnore` - Exclude a `public` field or getter method from the generated JSON schema for a tool’s parameters.
* `@JsonProperty` - Include a non-`public` field or getter method in the generated JSON schema for a tool’s parameters.

## Message batches

The SDK provides support for [Batch processing](https://platform.claude.com/docs/en/build-with-claude/batch-processing) under the `client.messages().batches()` namespace. See [Pagination](https://platform.claude.com/docs/en/cli-sdks-libraries/sdks/java#pagination) for how to list and paginate through batches.

## File uploads

The SDK defines methods that accept files through the `MultipartField` class:

```java
import com.anthropic.core.MultipartField;
import com.anthropic.models.files.FileMetadata;
import com.anthropic.models.files.FileUploadParams;
import java.io.InputStream;
import java.nio.file.Files;
import java.nio.file.Paths;

FileUploadParams params = FileUploadParams.builder()
    .file(
        MultipartField.<InputStream>builder()
            .value(Files.newInputStream(Paths.get("/path/to/file.pdf")))
            .contentType("application/pdf")
            .build()
    )
    .build();

FileMetadata fileMetadata = client.files().upload(params);
```

Or from an `InputStream`:

```java
import com.anthropic.core.MultipartField;
import com.anthropic.models.files.FileMetadata;
import com.anthropic.models.files.FileUploadParams;
import java.io.InputStream;
import java.net.URI;

FileUploadParams params = FileUploadParams.builder()
    .file(
        MultipartField.<InputStream>builder()
            .value(URI.create("https://example.com/path/to/file").toURL().openStream())
            .filename("document.pdf")
            .contentType("application/pdf")
            .build()
    )
    .build();

FileMetadata fileMetadata = client.files().upload(params);
```

Or from in-memory bytes:

```java
import com.anthropic.core.MultipartField;
import com.anthropic.models.files.FileMetadata;
import com.anthropic.models.files.FileUploadParams;
import java.io.ByteArrayInputStream;
import java.io.InputStream;

FileUploadParams params = FileUploadParams.builder()
    .file(
        MultipartField.<InputStream>builder()
            .value(new ByteArrayInputStream("content".getBytes()))
            .filename("document.txt")
            .contentType("text/plain")
            .build()
    )
    .build();

FileMetadata fileMetadata = client.files().upload(params);
```

### Binary responses

The SDK defines methods that return binary responses for API responses that aren’t necessarily parsed as JSON:

```java
import com.anthropic.core.http.HttpResponse;

HttpResponse response = client.files().download("file_abc123");
```

To save the response content to a file:

```java
import com.anthropic.core.http.HttpResponse;
import java.nio.file.Files;
import java.nio.file.Paths;
import java.nio.file.StandardCopyOption;

try (HttpResponse response = client.files().download(params)) {
    Files.copy(
        response.body(),
        Paths.get(path),
        StandardCopyOption.REPLACE_EXISTING
    );
} catch (Exception e) {
    IO.println("Something went wrong!");
    throw new RuntimeException(e);
}
```

Or transfer the response content to any `OutputStream`:

```java
import com.anthropic.core.http.HttpResponse;
import java.nio.file.Files;
import java.nio.file.Paths;

try (HttpResponse response = client.files().download(params)) {
    response.body().transferTo(Files.newOutputStream(Paths.get(path)));
} catch (Exception e) {
    IO.println("Something went wrong!");
    throw new RuntimeException(e);
}
```

## Error handling

The SDK throws a subclass of `AnthropicException` when a request fails. Causes include a connection failure and an error response from the API. These exceptions are unchecked. [SDK error types](https://platform.claude.com/docs/en/api/errors#sdk-error-types) lists the cases (including errors in a stream), and [Handle errors](https://platform.claude.com/docs/en/api/handle-errors) shows how to catch these exceptions.

Each exception for an error response extends `AnthropicServiceException`. To read the response’s headers, catch that class and call `headers()`. For example, `e.headers().values("retry-after")` returns that header’s values as a list.

## Request IDs

When using [raw responses](https://platform.claude.com/docs/en/cli-sdks-libraries/sdks/java#raw-response-access), you can access the `request-id` response header using the `requestId()` method:

```java
import com.anthropic.core.http.HttpResponseFor;
import com.anthropic.models.messages.Message;
import java.util.Optional;

HttpResponseFor<Message> message = client.messages().withRawResponse().create(params);

Optional<String> requestId = message.requestId();
```

Include this ID when you report a request to Anthropic. For more information on debugging requests, see the [Request ID](https://platform.claude.com/docs/en/api/errors#request-id) section of the API errors page.

## Retries

By default, the SDK retries certain errors up to two times (three attempts in all).

The SDK retries the following error types:

* Connection errors and timeouts
* 408 Request Timeout
* 409 Conflict
* 429 Too Many Requests
* 5xx server errors

If a response has an `x-should-retry` header (`true` or `false`), the SDK follows it instead of the status. Between attempts, the SDK waits as long as the `retry-after` header says, or it uses a short exponential backoff.

To set a custom number of retries, configure the client using the `maxRetries` method:

```java
import com.anthropic.client.AnthropicClient;
import com.anthropic.client.okhttp.AnthropicOkHttpClient;

AnthropicClient client = AnthropicOkHttpClient.builder()
    .fromEnv()
    .maxRetries(4)
    .build();
```

## Timeouts

Non-streaming requests time out after 10 minutes by default.

To set a custom timeout per-request:

```java
import com.anthropic.core.RequestOptions;
import com.anthropic.models.messages.Message;
import java.time.Duration;

Message message = client
    .messages()
    .create(params, RequestOptions.builder()
        .timeout(Duration.ofSeconds(30))
        .build());
```

Or configure the default for all method calls at the client level:

```java
import com.anthropic.client.AnthropicClient;
import com.anthropic.client.okhttp.AnthropicOkHttpClient;
import java.time.Duration;

AnthropicClient client = AnthropicOkHttpClient.builder()
    .fromEnv()
    .timeout(Duration.ofSeconds(30))
    .build();
```

A stream that has started fails after 5 minutes with no data. To change that limit, pass `Timeout.builder().read(Duration.ofMinutes(15)).build()` as the `timeout` of the streaming request (`Duration.ZERO` means no limit). A `timeout` for the whole request, such as `Duration.ofSeconds(30)`, also ends any stream that runs longer than that.

## Long requests

<Warning>
  Consider using [streaming](https://platform.claude.com/docs/en/cli-sdks-libraries/sdks/java#streaming) for longer-running requests.
</Warning>

Avoid setting a large `maxTokens` value without using streaming. Some networks might drop idle connections after a certain period of time, which can cause the request to fail or [time out](https://platform.claude.com/docs/en/cli-sdks-libraries/sdks/java#timeouts) without receiving a response from Anthropic. The SDK periodically pings the API to keep the connection alive and reduce the impact of these networks.

## Pagination

The SDK provides convenient ways to access paginated results either one page at a time or item-by-item across all pages.

### Auto-pagination

To iterate through all results across all pages, use the `autoPager()` method, which automatically fetches more pages as needed.

```java
import com.anthropic.models.messages.batches.BatchListPage;
import com.anthropic.models.messages.batches.MessageBatch;

BatchListPage page = client.messages().batches().list();

// Process as an Iterable
for (MessageBatch batch : page.autoPager()) {
    IO.println(batch);
}

// Process as a Stream
page.autoPager()
    .stream()
    .limit(50)
    .forEach(batch -> IO.println(batch));
```

When using the asynchronous client, the method returns an `AsyncStreamResponse`:

```java
import com.anthropic.core.http.AsyncStreamResponse;
import com.anthropic.models.messages.batches.BatchListPageAsync;
import com.anthropic.models.messages.batches.MessageBatch;
import java.util.Optional;
import java.util.concurrent.CompletableFuture;

CompletableFuture<BatchListPageAsync> pageFuture = client.async().messages().batches().list();

pageFuture.thenAccept(page -> page.autoPager().subscribe(batch -> {
    IO.println(batch);
}));

// If you need to handle errors or completion of the stream
pageFuture.thenAccept(page -> page.autoPager().subscribe(new AsyncStreamResponse.Handler<>() {
    @Override
    public void onNext(MessageBatch batch) {
        IO.println(batch);
    }

    @Override
    public void onComplete(Optional<Throwable> error) {
        if (error.isPresent()) {
            IO.println("Something went wrong!");
            throw new RuntimeException(error.get());
        } else {
            IO.println("No more!");
        }
    }
}));

// Or use futures
pageFuture.thenAccept(page -> page.autoPager()
    .subscribe(batch -> {
        IO.println(batch);
    })
    .onCompleteFuture()
    .whenComplete((unused, error) -> {
        if (error != null) {
            IO.println("Something went wrong!");
            throw new RuntimeException(error);
        } else {
            IO.println("No more!");
        }
    }));
```

### Manual pagination

To access individual page items and manually request the next page:

```java
import com.anthropic.models.messages.batches.BatchListPage;
import com.anthropic.models.messages.batches.MessageBatch;

BatchListPage page = client.messages().batches().list();
while (true) {
    for (MessageBatch batch : page.items()) {
        IO.println(batch);
    }

    if (!page.hasNextPage()) {
        break;
    }

    page = page.nextPage();
}
```

## Type system

### Immutability and builders

Request and response objects have no setters. Most of their classes have a builder and a `toBuilder()` method, which converts an instance back to a builder for making a modified copy. Unions and enum-like classes have neither. To create a union, call one of its static methods, such as `ContentBlockParam.ofText()`. For an enum-like class, such as `Model`, use its constants, or call `of()` for a value that has no constant.

```java
import com.anthropic.models.messages.MessageCreateParams;
import com.anthropic.models.messages.Model;

MessageCreateParams params = MessageCreateParams.builder()
    .maxTokens(1024L)
    .addUserMessage("Hello, Claude")
    .model(Model.CLAUDE_OPUS_5_6)
    .build();

// Create a modified copy using toBuilder()
MessageCreateParams modified = params.toBuilder()
    .maxTokens(2048L)
    .build();
```

Changing a builder doesn’t change an object that you already built, so `params` keeps its original values.

### Requests and responses

To send a request to the Claude API, build an instance of some `Params` class and pass it to the corresponding client method. When the response is received, it is deserialized into an instance of a Java class.

For example, `client.messages().create(...)` takes an instance of `MessageCreateParams` and returns an instance of `Message`.

### Undocumented parameters

To set undocumented parameters, call the `putAdditionalHeader()`, `putAdditionalQueryParam()`, or `putAdditionalBodyProperty()` method on the builder of a params class, such as `MessageCreateParams`:

```java
import com.anthropic.core.JsonValue;
import com.anthropic.models.messages.MessageCreateParams;

MessageCreateParams params = MessageCreateParams.builder()
    .putAdditionalHeader("Secret-Header", "42")
    .putAdditionalQueryParam("secret_query_param", "42")
    .putAdditionalBodyProperty("secretProperty", JsonValue.from("42"))
    .build();
```

These can be accessed on the built object later using the `_additionalHeaders()`, `_additionalQueryParams()`, and `_additionalBodyProperties()` methods.

<Warning>
  A value that you pass to a `putAdditional` method can replace a value that the client sets, such as a header. If you already set that name on the builder, the SDK can send both values. For security reasons, use these methods only with trusted input data.
</Warning>

To set undocumented parameters on nested headers, query parameters, or body classes:

```java
import com.anthropic.core.JsonValue;
import com.anthropic.models.messages.MessageCreateParams;
import com.anthropic.models.messages.Metadata;

MessageCreateParams params = MessageCreateParams.builder()
    .metadata(
        Metadata.builder()
            .putAdditionalProperty("secretProperty", JsonValue.from("42"))
            .build()
    )
    .build();
```

These properties can be accessed on the nested built object later using the `_additionalProperties()` method.

To set a documented JSON body parameter or property to a value that isn’t documented or that the SDK doesn’t support, pass a `JsonValue` object to its builder method:

```java
import com.anthropic.core.JsonValue;
import com.anthropic.models.messages.MessageCreateParams;
import com.anthropic.models.messages.Model;

MessageCreateParams params = MessageCreateParams.builder()
    .maxTokens(1024L)
    .addUserMessage("Hello, Claude")
    .model(Model.CLAUDE_OPUS_5_6)
    // For illustration: a string in place of the documented list
    .stopSequences(JsonValue.from("STOP"))
    .build();
```

This doesn’t work for `model`, `maxTokens`, or a non-null `thinking` value on a Messages request. The SDK reads these before it sends the request, so `create()` and `createStreaming()` throw an `AnthropicInvalidDataException`. For a model that has no constant, see [New or unreleased enum values](https://platform.claude.com/docs/en/cli-sdks-libraries/sdks/java#new-or-unreleased-enum-values).

### JsonValue creation

The most straightforward way to create a `JsonValue` is using its `from(...)` method:

```java
import com.anthropic.core.JsonValue;
import java.util.List;
import java.util.Map;

// Create primitive JSON values
JsonValue nullValue = JsonValue.from(null);

JsonValue booleanValue = JsonValue.from(true);

JsonValue numberValue = JsonValue.from(42);

JsonValue stringValue = JsonValue.from("Hello World!");

// Create a JSON array value equivalent to `["Hello", "World"]`
JsonValue arrayValue = JsonValue.from(List.of("Hello", "World"));

// Create a JSON object value equivalent to `{ "a": 1, "b": 2 }`
JsonValue objectValue = JsonValue.from(Map.of("a", 1, "b", 2));

// Create an arbitrarily nested JSON equivalent to:
// { "a": [1, 2], "b": [3, 4] }
JsonValue complexValue = JsonValue.from(Map.of("a", List.of(1, 2), "b", List.of(3, 4)));
```

### Forcibly omitting required parameters

Normally, a builder’s `build()` method throws an `IllegalStateException` if a required body parameter or property is unset. To forcibly omit one, pass `JsonMissing.of()` to its builder method:

```java
import com.anthropic.core.JsonMissing;
import com.anthropic.models.messages.MessageCreateParams;
import com.anthropic.models.messages.Model;

MessageCreateParams params = MessageCreateParams.builder()
    .maxTokens(1024L)
    .model(Model.CLAUDE_OPUS_5_6)
    // For illustration: omits messages, so create() gets an error from the API
    .messages(JsonMissing.of())
    .build();
```

This works for only some required parameters. On a Messages request, `create()` and `createStreaming()` throw an exception if you omit `model` or `maxTokens`. `createStreaming()` also throws one if you omit `messages`.

### Response properties

To access undocumented response properties, call the `_additionalProperties()` method:

```java
import com.anthropic.core.JsonValue;
import java.util.Map;

Map<String, JsonValue> additionalProperties = client
    .messages()
    .create(params)
    ._additionalProperties();

JsonValue secretPropertyValue = additionalProperties.get("secretProperty");

String result = secretPropertyValue.accept(new JsonValue.Visitor<>() {
    @Override
    public String visitNull() {
        return "It's null!";
    }

    @Override
    public String visitBoolean(boolean value) {
        return "It's a boolean!";
    }

    @Override
    public String visitNumber(Number value) {
        return "It's a number!";
    }

    // Other methods include `visitMissing`, `visitString`, `visitArray`, and `visitObject`
    // The default implementation of each unimplemented method delegates to `visitDefault`,
    // which throws by default, but can also be overridden
});
```

To access a property’s raw JSON value, call its `_` prefixed method:

```java
import java.util.Optional;
import com.anthropic.core.JsonField;

JsonField<String> id = client.messages().create(params)._id();

if (id.isMissing()) {
    // The property is absent from the JSON response
} else if (id.isNull()) {
    // The property was set to literal null
} else {
    // Check if value was provided as a string
    // Other methods include `asNumber()` and `asBoolean()`.
    Optional<String> jsonString = id.asString();

    // If the value isn't the documented type, try to deserialize into a custom type
    Optional<MyClass> myObject = id.asUnknown().map(value -> value.convert(MyClass.class));
}
```

### Response validation

By default, the SDK does not throw an exception when the API returns a response that doesn’t match the expected type. It throws `AnthropicInvalidDataException` only if you directly access the property.

To check that the response is completely well-typed upfront, call `validate()`:

```java
import com.anthropic.models.messages.Message;

Message message = client.messages().create(params).validate();
```

Or configure per-request:

```java
import com.anthropic.core.RequestOptions;
import com.anthropic.models.messages.Message;

Message message = client
    .messages()
    .create(params, RequestOptions.builder()
        .responseValidation(true)
        .build());
```

Or configure the default for all method calls at the client level:

```java
import com.anthropic.client.AnthropicClient;
import com.anthropic.client.okhttp.AnthropicOkHttpClient;

AnthropicClient client = AnthropicOkHttpClient.builder()
    .fromEnv()
    .responseValidation(true)
    .build();
```

## HTTP client customization

### Proxy configuration

By default, the client uses the JVM’s proxy settings, such as `-Dhttps.proxyHost`. To set a proxy in your code, pass `proxy()` a `Proxy` object with the proxy’s hostname and port:

```java
import com.anthropic.client.AnthropicClient;
import com.anthropic.client.okhttp.AnthropicOkHttpClient;
import java.net.InetSocketAddress;
import java.net.Proxy;

AnthropicClient client = AnthropicOkHttpClient.builder()
    .fromEnv()
    .proxy(new Proxy(Proxy.Type.HTTP, new InetSocketAddress("proxy.example.com", 8080)))
    .build();
```

`Proxy.Type.HTTP` also carries HTTPS requests. If the proxy needs a password, call `proxyAuthenticator()` on the builder too.

### HTTPS / SSL configuration

<Note>
  Most applications should not call these methods, and instead use the system defaults. The defaults include special optimizations that can be lost if the implementations are modified.
</Note>

```java
import com.anthropic.client.AnthropicClient;
import com.anthropic.client.okhttp.AnthropicOkHttpClient;

AnthropicClient client = AnthropicOkHttpClient.builder()
    .fromEnv()
    .sslSocketFactory(yourSSLSocketFactory)
    .trustManager(yourTrustManager)
    .hostnameVerifier(yourHostnameVerifier)
    .build();
```

### Custom HTTP client

The SDK consists of three artifacts:

* `anthropic-java-core` - Contains core SDK logic and does not depend on OkHttp. Exposes `AnthropicClient`, `AnthropicClientAsync`, and their implementation classes, all of which can work with any HTTP client.
* `anthropic-java-client-okhttp` - Depends on OkHttp. Exposes `AnthropicOkHttpClient` and `AnthropicOkHttpClientAsync`.
* `anthropic-java` - Depends on and exposes the APIs of both `anthropic-java-core` and `anthropic-java-client-okhttp`. Does not have its own logic.

This structure allows replacing the SDK’s default HTTP client without pulling in unnecessary dependencies.

#### Customized OkHttpClient

<Tip>
  Try the available [network options](https://platform.claude.com/docs/en/cli-sdks-libraries/sdks/java#retries) before replacing the default client.
</Tip>

To use a customized `OkHttpClient`:

1. Replace your `anthropic-java` dependency with `anthropic-java-core`.
2. Copy `anthropic-java-client-okhttp`’s `OkHttpClient` class into your code and customize it.
3. Construct `AnthropicClientImpl` or `AnthropicClientAsyncImpl` using your customized client.

#### Completely custom HTTP client

To use a completely custom HTTP client:

1. Replace your `anthropic-java` dependency with `anthropic-java-core`.
2. Write a class that implements the `HttpClient` interface.
3. Construct `AnthropicClientImpl` or `AnthropicClientAsyncImpl` using your new client class.

## Platform integrations

<Note>
  For detailed platform setup guides with code examples, see:

  * [Amazon Bedrock (`bedrock-mantle`)](https://platform.claude.com/docs/en/build-with-claude/claude-in-amazon-bedrock)
  * [Amazon Bedrock (`bedrock-runtime`)](https://platform.claude.com/docs/en/build-with-claude/claude-on-amazon-bedrock-legacy)
  * [Claude Platform on AWS](https://platform.claude.com/docs/en/build-with-claude/claude-platform-on-aws)
  * [Claude Models on Google Cloud (Google managed)](https://platform.claude.com/docs/en/build-with-claude/claude-models-on-google-cloud/google-managed)
  * [Microsoft Foundry](https://platform.claude.com/docs/en/build-with-claude/claude-in-microsoft-foundry)

  See also [Claude Models on Google Cloud (Anthropic managed)](https://platform.claude.com/docs/en/build-with-claude/claude-models-on-google-cloud/anthropic-managed).
</Note>

The Java SDK supports the following platforms through separate dependencies that provide platform-specific `Backend` implementations:

* **Claude Models on Google Cloud (Google managed):** `com.anthropic:anthropic-java-vertex`: Use `VertexBackend.builder()` or `VertexBackend.fromEnv()`. `fromEnv()` reads `CLOUD_ML_REGION` and `ANTHROPIC_VERTEX_PROJECT_ID` and uses Application Default Credentials.
* **Bedrock:** `com.anthropic:anthropic-java-bedrock`: Use `BedrockMantleBackend.fromEnv()` or `BedrockMantleBackend.builder()` for the `bedrock-mantle` endpoint, or `BedrockBackend.fromEnv()` or `BedrockBackend.builder()` for the `InvokeModel` API on the `bedrock-runtime` endpoint.
* **Claude Platform on AWS:** `com.anthropic:anthropic-java-aws`: Use `AwsBackend.fromEnv()` (reads `ANTHROPIC_AWS_WORKSPACE_ID` and the AWS default region/credential chain) or `AwsBackend.builder()`. Available in beta.
* **Foundry:** `com.anthropic:anthropic-java-foundry`: Use `FoundryBackend.fromEnv()` or `FoundryBackend.builder()`.

The Java SDK also supports Claude Models on Google Cloud (Anthropic managed) through `GoogleCloudBackend`, from the `com.anthropic:anthropic-java-google-cloud` dependency. This backend is in beta. Create it with `GoogleCloudBackend.builder()` or `GoogleCloudBackend.fromEnv()`. `fromEnv()` reads `ANTHROPIC_GOOGLE_CLOUD_WORKSPACE_ID`, `ANTHROPIC_GOOGLE_CLOUD_PROJECT`, and Google Application Default Credentials. See [Project, location, and workspace resolution](https://platform.claude.com/docs/en/build-with-claude/claude-models-on-google-cloud/anthropic-managed#project-location-and-workspace-resolution).

Install each platform artifact alongside the base `anthropic-java` dependency, as shown in [Add-ons](https://platform.claude.com/docs/en/cli-sdks-libraries/sdks/java#add-ons). Each `Backend` implementation is passed to the client with `.backend()` on `AnthropicOkHttpClient.builder()`.

## Advanced usage

### Raw response access

To access HTTP headers, status codes, and the raw response body, prefix any HTTP method call with `withRawResponse()`:

```java
import com.anthropic.client.AnthropicClient;
import com.anthropic.client.okhttp.AnthropicOkHttpClient;
import com.anthropic.core.http.Headers;
import com.anthropic.core.http.HttpResponseFor;
import com.anthropic.models.messages.Message;
import com.anthropic.models.messages.MessageCreateParams;
import com.anthropic.models.messages.Model;

AnthropicClient client = AnthropicOkHttpClient.fromEnv();

MessageCreateParams params = MessageCreateParams.builder()
    .maxTokens(1024L)
    .addUserMessage("Hello, Claude")
    .model(Model.CLAUDE_OPUS_5_6)
    .build();

HttpResponseFor<Message> message = client.messages().withRawResponse().create(params);

int statusCode = message.statusCode();

Headers headers = message.headers();
```

You can still deserialize the response into an instance of a Java class if needed:

```java
import com.anthropic.models.messages.Message;

Message parsedMessage = message.parse();
```

### Logging

Enable logging by setting the `ANTHROPIC_LOG` environment variable to `info`:

```bash
export ANTHROPIC_LOG=info
```

Or to `debug` for more verbose logging:

```bash
export ANTHROPIC_LOG=debug
```

<Accordion title="Jackson compatibility">
  The SDK depends on Jackson for JSON serialization/deserialization. It is compatible with version 2.13.4 or higher, but depends on version 2.19.4 by default.

  The SDK throws an exception if it detects an incompatible Jackson version at runtime (for example, if the default version was overridden in your Maven or Gradle config).

  If the SDK threw an exception, but you’re certain the version is compatible, then disable the version check using `checkJacksonVersionCompatibility` on `AnthropicOkHttpClient` or `AnthropicOkHttpClientAsync`.

  <Warning>
    There is no guarantee that the SDK works correctly when the Jackson version check is disabled.
  </Warning>

  There are also bugs in older Jackson versions that can affect the SDK. The SDK doesn’t work around all Jackson bugs and expects users to upgrade Jackson for those instead.
</Accordion>

<Accordion title="ProGuard/R8 configuration">
  Although the SDK uses reflection, it is still usable with ProGuard and R8 because `anthropic-java-core` is published with a configuration file containing keep rules.

  ProGuard and R8 should automatically detect and use the published rules, but you can also manually copy the keep rules if necessary.
</Accordion>

### OpenTelemetry tracing

When your application registers an OpenTelemetry tracer provider, the SDK emits a span for each request that it sends. To send the spans to your observability platform, see [Set up OpenTelemetry with the Anthropic SDK](https://platform.claude.com/docs/en/manage-claude/opentelemetry/sdk).

### Undocumented API functionality

The SDK is typed for convenient usage of the documented API. However, it also supports working with undocumented or not yet supported parts of the API.

#### Undocumented request parameters

To set undocumented request parameters, use the `putAdditionalHeader`, `putAdditionalQueryParam`, or `putAdditionalBodyProperty` methods as described in [Undocumented parameters](https://platform.claude.com/docs/en/cli-sdks-libraries/sdks/java#undocumented-parameters).

#### Undocumented response properties

To access undocumented response properties, use the `_additionalProperties()` method as described in [Response properties](https://platform.claude.com/docs/en/cli-sdks-libraries/sdks/java#response-properties).

#### New or unreleased enum values

Enum-like classes in the SDK, such as `Model` and `AnthropicBeta`, are not closed Java `enum` types. Each one provides an `of(String)` factory method that accepts any string, so you can use values that have not been added to the SDK yet, such as a model or beta header released after your SDK version:

```java
import com.anthropic.models.beta.AnthropicBeta;
import com.anthropic.models.messages.Model;

Model model = Model.of("some-new-model");
AnthropicBeta beta = AnthropicBeta.of("some-new-beta-2026-01-01");
```

Builder methods that take these types often also provide a `String` overload that calls `of(...)` for you:

```java
import com.anthropic.models.messages.MessageCreateParams;

MessageCreateParams params = MessageCreateParams.builder()
    .model("some-new-model") // same as .model(Model.of("some-new-model"))
    .maxTokens(1024L)
    .addUserMessage("Hello, Claude")
    .build();
```

Prefer the well-typed constants (for example, `Model.CLAUDE_OPUS_5`) so you get auto-complete and deprecation warnings. The `String` overloads and `of(...)` are primarily for setting the field to an undocumented or not yet supported value while waiting for an SDK release that includes it.

## Beta features

Beta features are available before general release to get early feedback and test new functionality. You can check the availability of all of Claude’s capabilities and tools in the [Features overview](https://platform.claude.com/docs/en/build-with-claude/overview).

You can access most beta API features through the `beta()` method on the client. To enable a particular beta feature, add the appropriate [beta header](https://platform.claude.com/docs/en/api/beta-headers) with `.addBeta()` when building the message parameters.

For example, to enable [context editing](https://platform.claude.com/docs/en/build-with-claude/context-editing):

```java
import com.anthropic.models.beta.AnthropicBeta;
import com.anthropic.models.beta.messages.BetaMessage;
import com.anthropic.models.beta.messages.MessageCreateParams;
// ...
void main() {
    AnthropicClient client = AnthropicOkHttpClient.fromEnv();

    BetaMessage message = client.beta().messages().create(
        MessageCreateParams.builder()
            .model(Model.CLAUDE_OPUS_5_6)
            .maxTokens(1024L)
            .addBeta(AnthropicBeta.CONTEXT_MANAGEMENT_2025_06_27)
            .addUserMessage("Hello, Claude")
            .build());
}
```

## Frequently asked questions

<AccordionGroup>
  <Accordion title="Why doesn’t the SDK use plain enum classes?">
    Java `enum` classes are not trivially forward compatible. Using them in the SDK could cause runtime exceptions if the API is updated to respond with a new enum value.

    Because these classes are open, you can also construct them with any string value through their `of(String)` factory method. See [New or unreleased enum values](https://platform.claude.com/docs/en/cli-sdks-libraries/sdks/java#new-or-unreleased-enum-values) if you need to use a value that isn’t in your SDK version yet.
  </Accordion>

  <Accordion title="Why are fields represented using JsonField<T> instead of just plain T?">
    Using `JsonField<T>` enables a few features:

    * Allowing usage of undocumented API functionality
    * Lazily validating the API response against the expected shape
    * Representing absent versus explicitly null values
  </Accordion>

  <Accordion title="Why doesn’t the SDK use data classes?">
    It is not backwards compatible to add new fields to a data class, and the SDK avoids introducing a breaking change every time a field is added to a class.
  </Accordion>

  <Accordion title="Why doesn’t the SDK use checked exceptions?">
    Checked exceptions are widely considered a mistake in the Java programming language. In fact, they were omitted from Kotlin for this reason.

    Checked exceptions:

    * Are verbose to handle
    * Encourage error handling at the wrong level of abstraction, where nothing can be done about the error
    * Are tedious to propagate because of the function coloring problem
    * Don’t work well with lambdas (also because of the function coloring problem)
  </Accordion>
</AccordionGroup>

## Semantic versioning

This package generally follows [SemVer](https://semver.org/spec/v2.0.0.html) conventions, though certain backward-incompatible changes may be released as minor versions:

1. Changes to library internals that are technically public but not intended or documented for external use.
2. Changes that aren’t expected to impact the vast majority of users in practice.

Every request to the Claude API uses an API version. With this SDK, your requests use the API version that was current when your SDK’s major version was released, so you move to a new API version by upgrading to a new major version. Version 3.0.0 is the first to use `2026-10-21`. See [Migrating to API version 2026-10-21](https://platform.claude.com/docs/en/api/migration-2026-10-21#upgrade) for how to upgrade.

## Additional resources

* [GitHub repository](https://github.com/anthropics/anthropic-sdk-java)
* [Javadocs](https://javadoc.io/doc/com.anthropic/anthropic-java)
* [Java API Reference](https://platform.claude.com/docs/en/api/java)
* [Streaming messages](https://platform.claude.com/docs/en/build-with-claude/streaming)
* [Tool use with Claude](https://platform.claude.com/docs/en/agents-and-tools/tool-use/overview)