---
title: PHP SDK
url: https://platform.claude.com/docs/en/cli-sdks-libraries/sdks/php
description: Install and configure the Anthropic PHP SDK with value objects and builder patterns
---

The Anthropic PHP library provides convenient access to the Claude API from any PHP 8.1.0+ application.

<Info>
  This page covers what’s specific to the PHP SDK. To use Claude’s features, such as tools and structured outputs, see the guides in the [Features overview](https://platform.claude.com/docs/en/build-with-claude/overview). For every API method and parameter, see the [PHP API Reference](https://platform.claude.com/docs/en/api/php).
</Info>

## Installation

The SDK uses [PSR-18](https://www.php-fig.org/psr/psr-18/) for HTTP and discovers any installed PSR-18 client automatically. [Guzzle](https://docs.guzzlephp.org/) is recommended because the SDK configures it for streaming with no additional setup:

```bash
composer require "anthropic-ai/sdk" "guzzlehttp/guzzle:^7"
```

## Requirements

PHP 8.1.0 or higher.

## Usage

This library uses named parameters to specify optional arguments. Parameters with a default value must be set by name.

```php
$client = new Client();

$message = $client->messages->create(
    maxTokens: 1024,
    messages: [['role' => 'user', 'content' => 'Hello, Claude']],
    model: Model::CLAUDE_OPUS_5_6,
);

$textBlock = array_find($message->content, static fn ($block): bool => $block instanceof \Anthropic\Messages\TextBlock);
echo $textBlock?->text;
```

For authentication options, including Workload Identity Federation, see [Authentication](https://platform.claude.com/docs/en/manage-claude/authentication). If your API key is a [personal or service account key](https://platform.claude.com/docs/en/manage-claude/api-keys#key-types) scoped to the organization, set the workspace ID in the `anthropic-workspace-id` request header. For this SDK’s per-request option, see [Select a workspace](https://platform.claude.com/docs/en/manage-claude/api-keys#select-a-workspace) on the Developer API keys page.

## Value objects

The recommended way to initialize value objects is the static `with` constructor `Base64ImageSource::with(data: 'U3RhaW5sZXNzIHJvY2tz', ...)` with named parameters.

However, builders are also provided, for example `(new Base64ImageSource())->withData('U3RhaW5sZXNzIHJvY2tz')`.

## Streaming

The SDK provides support for streaming responses using Server-Sent Events (SSE).

```php
$client = new Client();

$stream = $client->messages->createStream(
    maxTokens: 1024,
    messages: [['role' => 'user', 'content' => 'Hello, Claude']],
    model: Model::CLAUDE_OPUS_5_6,
);

foreach ($stream as $event) {
    echo $event->type . PHP_EOL;
}
```

Streaming requires an HTTP client that returns the response body incrementally. When Guzzle is the discovered PSR-18 client, the SDK configures it for streaming automatically. With a buffering client, the `foreach` loop yields every event at once when the response completes instead of incrementally; if you observe that symptom, install Guzzle or supply a streaming-capable PSR-18 client through the `streamingTransporter` request option:

```php
use Anthropic\RequestOptions;
use GuzzleHttp\Client as GuzzleClient;

$myStreamingClient = new GuzzleClient(['stream' => true]);
$client = new Client(
    requestOptions: RequestOptions::with(streamingTransporter: $myStreamingClient),
);
```

## Error handling

The SDK throws a subclass of `Anthropic\Core\Exceptions\APIException` when it can’t connect to the API or when the API returns an error response (4xx or 5xx). [SDK error types](https://platform.claude.com/docs/en/api/errors#sdk-error-types) lists the classes, and [Handle errors](https://platform.claude.com/docs/en/api/handle-errors) shows how to catch them.

To see why a connection failed or timed out, call `getPrevious()` on the `Anthropic\Core\Exceptions\APIConnectionException`. The method returns the underlying exception or `null` if there isn’t one.

## Retries

By default, the SDK retries certain errors up to two times (three attempts in all). It retries connection errors, timeouts, 408 Request Timeout, 409 Conflict, 429 Too Many Requests, and 5xx server errors.

If a response has an `x-should-retry` header (`true` or `false`), the SDK follows it instead of the status. Between attempts, the SDK waits as long as the `retry-after` header says, or it uses a short exponential backoff.

Use the `maxRetries` request option to configure or disable retries:

```php
use Anthropic\Messages\Model;
use Anthropic\RequestOptions;

// Configure the default for all requests:
$client = new Client(requestOptions: RequestOptions::with(maxRetries: 0));

// Or, configure per-request:
$result = $client->messages->create(
    maxTokens: 1024,
    messages: [['role' => 'user', 'content' => 'Hello, Claude']],
    model: Model::CLAUDE_OPUS_5_6,
    requestOptions: RequestOptions::with(maxRetries: 5),
);
```

## Timeouts

By default, non-streaming requests time out after 10 minutes. Use the `timeout` request option (in seconds) to configure this:

```php
use Anthropic\Messages\Model;
use Anthropic\RequestOptions;

// Configure the default for all requests:
$client = new Client(requestOptions: RequestOptions::with(timeout: 20));

// Or, configure per-request:
$result = $client->messages->create(
    maxTokens: 1024,
    messages: [['role' => 'user', 'content' => 'Hello, Claude']],
    model: Model::CLAUDE_OPUS_5_6,
    requestOptions: RequestOptions::with(timeout: 60),
);
```

By default, a stream that has started fails after 5 minutes with no data. To change that limit, set the `streamIdleTimeout` request option (in seconds) in the same way.

## Pagination

List methods in the Claude API are paginated.

This library provides auto-paginating iterators with each list response, so you do not have to request successive pages manually:

```php
$client = new Client();

$page = $client->beta->messages->batches->list(limit: 20);

// fetch items from the current page
foreach ($page->getItems() as $item) {
    echo $item->id, PHP_EOL;
}
// make additional network requests to fetch items from all pages, including and after the current page
// ...
foreach ($page->pagingEachItem() as $item) {
    echo $item->id, PHP_EOL;
    // ...
}
```

## Advanced usage

### OpenTelemetry tracing

When your application registers an OpenTelemetry tracer provider, the SDK emits a span for each request that it sends. To send the spans to your observability platform, see [Set up OpenTelemetry with the Anthropic SDK](https://platform.claude.com/docs/en/manage-claude/opentelemetry/sdk).

### Undocumented properties

You can send undocumented parameters to any endpoint, and read undocumented response properties, as follows:

```php
<?php
// ...
use Anthropic\RequestOptions;
// ...
$message = $client->messages->create(
    maxTokens: 1024,
    messages: [['role' => 'user', 'content' => 'Hello, Claude']],
    model: 'claude-opus-5-6',
    requestOptions: RequestOptions::with(
        extraQueryParams: ['my_query_parameter' => 'value'],
        extraBodyParams: ['my_body_parameter' => 'value'],
        extraHeaders: ['my-header' => 'value'],
    ),
);
```

Write keys as the API spells them, such as `max_tokens`. If a body key or header matches a documented parameter, the result depends on the option:

* **`extraBodyParams`:** The extra value replaces the whole parameter, including any nested values.
* **`extraHeaders`:** The extra value replaces the header, even one that the SDK sets by default.

Some headers are exceptions. For example, if the client gets its token from a CLI sign-in or Workload Identity Federation, the SDK sets `Authorization` itself. To send betas, use a beta method’s `betas` parameter instead of an `anthropic-beta` header (see [Beta headers](https://platform.claude.com/docs/en/api/beta-headers)).

Set each query parameter in one place: as a documented parameter or in `extraQueryParams`.

### Undocumented request parameters

If you want to explicitly send an extra parameter, you can do so with the `extraQueryParams`, `extraBodyParams`, and `extraHeaders` options under `RequestOptions::with()` when making a request, as seen in the preceding example.

### Undocumented endpoints

To make requests to undocumented endpoints while retaining the benefit of authentication, retries, and other client features, you can make requests using `client->request`, as follows:

```php
$client = new Client();

$response = $client->request(
    method: 'post',
    path: '/undocumented/endpoint',
    query: ['dog' => 'woof'],
    headers: ['useful-header' => 'interesting-value'],
    body: ['hello' => 'world']
);
```

### Middleware

Middleware runs your code around every HTTP request the client sends. [SDK middleware](https://platform.claude.com/docs/en/cli-sdks-libraries/middleware) shows how to register a middleware and the order in which several run. This section covers the details that are specific to the PHP SDK.

A middleware is a callable that takes the request and `$next`, or an instance of a class that implements `Anthropic\Middleware`, whose `handle()` method has the same signature. The `middleware` request option accepts both:

```php
use Anthropic\Middleware;
use Psr\Http\Message\RequestInterface;
use Psr\Http\Message\ResponseInterface;

final class TracingMiddleware implements Middleware
{
    public function handle(RequestInterface $request, \Closure $next): ResponseInterface
    {
        return $next($request->withHeader('x-trace-id', bin2hex(random_bytes(8))));
    }
}

$client = new Client(requestOptions: ['middleware' => [new TracingMiddleware()]]);
```

`$next` runs the rest of the chain and sends the request. Call it once to forward the request, skip the call to return your own response (such as a cached one), or call it several times to send follow-up requests (such as a custom retry).

The SDK also passes every middleware a third argument: the request’s `Anthropic\RequestOptions`, which merges the client’s options with the options of the call. To read an option such as `fallbackState`, declare an optional third parameter, `?RequestOptions $options = null`. Treat the object as read-only, because every middleware and every retry of the request shares it. If your callable already has a third parameter with another purpose, rewrite it, because the SDK fills that parameter on every call.

At runtime:

* **Retries:** Middleware runs once for each HTTP attempt, inside the SDK’s retry loop, so it runs again on each retry.
* **Error responses:** `$next` returns a response for every HTTP status. The SDK throws its [typed exceptions](https://platform.claude.com/docs/en/cli-sdks-libraries/sdks/php#error-handling) only after the whole chain returns, so a middleware can inspect or replace a 4xx or 5xx response.
* **Exceptions:** An exception that a middleware throws reaches your code unchanged, except in two cases. The SDK handles a PSR-18 `ClientExceptionInterface` as a connection error, which surfaces as `APIConnectionException`. It retries the attempt after an `Anthropic\Core\Exceptions\RetryableException`, and throws that exception unchanged when no retries are left.
* **Authentication:** Inside the innermost `$next`, the SDK refreshes access tokens and signs or authorizes requests to cloud platforms. A request that your middleware changes is therefore signed after the change, and again each time you call `$next`.
* **Response bodies:** A middleware that reads the response body must rewind it, or return `$response->withBody(...)` with a new body, so that the SDK can still decode it. A streaming body can’t be rewound, so pass it through unread.

## Platform integrations

<Note>
  For detailed platform setup guides with code examples, see:

  * [Amazon Bedrock (`bedrock-mantle`)](https://platform.claude.com/docs/en/build-with-claude/claude-in-amazon-bedrock)
  * [Amazon Bedrock (`bedrock-runtime`)](https://platform.claude.com/docs/en/build-with-claude/claude-on-amazon-bedrock-legacy)
  * [Claude Platform on AWS](https://platform.claude.com/docs/en/build-with-claude/claude-platform-on-aws)
  * [Claude Models on Google Cloud (Google managed)](https://platform.claude.com/docs/en/build-with-claude/claude-models-on-google-cloud/google-managed)
  * [Microsoft Foundry](https://platform.claude.com/docs/en/build-with-claude/claude-in-microsoft-foundry)

  See also [Claude Models on Google Cloud (Anthropic managed)](https://platform.claude.com/docs/en/build-with-claude/claude-models-on-google-cloud/anthropic-managed).
</Note>

The PHP SDK supports the following platforms:

* **Claude Models on Google Cloud (Google managed):** `Anthropic\Vertex\Client`. Use `::fromEnvironment()`.
* **Amazon Bedrock (`bedrock-mantle`):** `Anthropic\Bedrock\MantleClient`. Use `new MantleClient(awsRegion: ...)`.
* **Amazon Bedrock (`bedrock-runtime`):** `Anthropic\Bedrock\Client`, for the `InvokeModel` API. Use `::fromEnvironment()` or `::withCredentials()`.
* **Claude Platform on AWS:** `Anthropic\Aws\Client` (requires `aws/aws-sdk-php` as a soft dependency). Use `new Anthropic\Aws\Client(workspaceId: ...)` or set `ANTHROPIC_AWS_WORKSPACE_ID`. Available in beta.
* **Foundry:** `Anthropic\Foundry\Client`. Use `::withCredentials()`.

The PHP SDK also supports Claude Models on Google Cloud (Anthropic managed) through `Anthropic\GoogleCloud\Client`. This client is in beta. `Anthropic\GoogleCloud\Client` requires `google/auth` as a soft dependency. Use `new Anthropic\GoogleCloud\Client(workspaceId: ...)` or set the `ANTHROPIC_GOOGLE_CLOUD_WORKSPACE_ID` environment variable. See [Project, location, and workspace resolution](https://platform.claude.com/docs/en/build-with-claude/claude-models-on-google-cloud/anthropic-managed#project-location-and-workspace-resolution).

## Semantic versioning

This package follows [SemVer](https://semver.org/spec/v2.0.0.html) conventions.

This package considers improvements to the (non-runtime) PHPDoc type definitions to be non-breaking changes.

Every request to the Claude API uses an API version. With this SDK, your requests use the API version that was current when your SDK’s major version was released, so you move to a new API version by upgrading to a new major version. Version 1.0.0 is the first to use `2026-10-21`. See [Migrating to API version 2026-10-21](https://platform.claude.com/docs/en/api/migration-2026-10-21#upgrade) for how to upgrade.

## Additional resources

* [GitHub repository](https://github.com/anthropics/anthropic-sdk-php)
* [Packagist](https://packagist.org/packages/anthropic-ai/sdk)
* [PHP API Reference](https://platform.claude.com/docs/en/api/php)
* [Streaming Messages](https://platform.claude.com/docs/en/build-with-claude/streaming)