---
title: Python SDK
url: https://platform.claude.com/docs/en/cli-sdks-libraries/sdks/python
description: Install and configure the Anthropic Python SDK with sync and async client support
---

The Anthropic Python SDK provides convenient access to the Claude API from Python applications. It supports both synchronous and asynchronous operations, streaming, and integrations with Amazon Bedrock, Claude Platform on AWS, Claude Models on Google Cloud (Anthropic managed), Claude Models on Google Cloud (Google managed), and Microsoft Foundry.

<Info>
  This page covers what’s specific to the Python SDK. To use Claude’s features, such as tools and structured outputs, see the guides in the [Features overview](https://platform.claude.com/docs/en/build-with-claude/overview). For every API method and parameter, see the [Python API Reference](https://platform.claude.com/docs/en/api/python).
</Info>

## Installation

```bash
pip install anthropic
```

For platform-specific integrations or improved async performance, install with extras:

```bash
# For Amazon Bedrock support
pip install "anthropic[bedrock]"

# For Claude Models on Google Cloud (Google managed) support
pip install "anthropic[vertex]"

# For Claude Platform on AWS support
pip install "anthropic[aws]"

# Microsoft Foundry support is included in the base package

# For improved async performance with aiohttp
pip install "anthropic[aiohttp]"
```

To use Claude Models on Google Cloud (Anthropic managed), run `pip install "anthropic[google_cloud]"`.

## Requirements

Python 3.10 or later is required. If you are upgrading from a 0.x release of the SDK, see the [v1 migration guide](https://github.com/anthropics/anthropic-sdk-python/blob/main/MIGRATION.md) for the list of breaking changes.

## Usage

```python
import os
from anthropic import Anthropic

client = Anthropic(
    # This is the default and can be omitted
    api_key=os.environ.get("ANTHROPIC_API_KEY"),
)

message = client.messages.create(
    max_tokens=1024,
    messages=[
        {
            "role": "user",
            "content": "Hello, Claude",
        }
    ],
    model="claude-opus-5-6",
)

for block in message.content:
    if block.type == "text":
        print(block.text)
```

<Tip>
  Consider using [python-dotenv](https://pypi.org/project/python-dotenv/) to add `ANTHROPIC_API_KEY="my-anthropic-api-key"` to your `.env` file so that your API key isn’t stored in source control.
</Tip>

For authentication options, including Workload Identity Federation, see [Authentication](https://platform.claude.com/docs/en/manage-claude/authentication). If your API key is a [personal or service account key](https://platform.claude.com/docs/en/manage-claude/api-keys#key-types) scoped to the organization, set the workspace ID in the `anthropic-workspace-id` request header. For this SDK’s per-request option, see [Select a workspace](https://platform.claude.com/docs/en/manage-claude/api-keys#select-a-workspace) on the Developer API keys page.

## Async usage

```python
import os
import asyncio
from anthropic import AsyncAnthropic

client = AsyncAnthropic(
    api_key=os.environ.get("ANTHROPIC_API_KEY"),
)


async def main() -> None:
    message = await client.messages.create(
        max_tokens=1024,
        messages=[
            {
                "role": "user",
                "content": "Hello, Claude",
            }
        ],
        model="claude-opus-5-6",
    )
    print(message.content)


asyncio.run(main())
```

### Using aiohttp for better concurrency

For improved async performance, you can use the `aiohttp` HTTP backend instead of the default `httpx2`:

```python
import os
import asyncio
from anthropic import AsyncAnthropic, DefaultAioHttpClient


async def main() -> None:
    async with AsyncAnthropic(
        api_key=os.environ.get("ANTHROPIC_API_KEY"),
        http_client=DefaultAioHttpClient(),
    ) as client:
        message = await client.messages.create(
            max_tokens=1024,
            messages=[
                {
                    "role": "user",
                    "content": "Hello, Claude",
                }
            ],
            model="claude-opus-5-6",
        )
        print(message.content)


asyncio.run(main())
```

## Streaming responses

The SDK provides support for streaming responses using Server-Sent Events (SSE).

```python
client = Anthropic()

stream = client.messages.create(
    max_tokens=1024,
    messages=[
        {
            "role": "user",
            "content": "Hello, Claude",
        }
    ],
    model="claude-opus-5-6",
    stream=True,
)
for event in stream:
    print(event.type)
```

The async client uses the exact same interface:

```python
client = AsyncAnthropic()

stream = await client.messages.create(
    max_tokens=1024,
    messages=[
        {
            "role": "user",
            "content": "Hello, Claude",
        }
    ],
    model="claude-opus-5-6",
    stream=True,
)
async for event in stream:
    print(event.type)
```

### Streaming helpers

The SDK also provides streaming helpers that use context managers and provide access to the accumulated text and the final message:

```python
async def main() -> None:
    async with client.messages.stream(
        max_tokens=1024,
        messages=[
            {
                "role": "user",
                "content": "Say hello there!",
            }
        ],
        model="claude-opus-5-6",
    ) as stream:
        async for text in stream.text_stream:
            print(text, end="", flush=True)
        print()

        message = await stream.get_final_message()
        print(message.to_json())


asyncio.run(main())
```

Streaming with `client.messages.stream(...)` exposes various helpers including accumulation and SDK-specific events.

Alternatively, you can use `client.messages.create(..., stream=True)`, which only returns an iterable of the events in the stream and uses less memory (it doesn’t build up a final message object for you).

## Token counting

You can see the exact usage for a given request through the `usage` response property:

```python
message = client.messages.create(...)
print(message.usage)
# Usage(input_tokens=25, output_tokens=13)
```

You can also count tokens before making a request:

```python
count = client.messages.count_tokens(
    model="claude-opus-5-6",
    messages=[{"role": "user", "content": "Hello, world"}],
)
print(count.input_tokens)  # 10
```

## Tool use

This SDK provides support for tool use, also known as function calling. For more details, see [Tool use with Claude](https://platform.claude.com/docs/en/agents-and-tools/tool-use/overview).

### Tool helpers

The SDK provides helpers for defining and running tools as pure Python functions. The `@beta_tool` decorator generates the tool schema from the function signature and docstring:

```python
import json
from anthropic import Anthropic, beta_tool

client = Anthropic()


@beta_tool
def get_weather(location: str) -> str:
    """Get the weather for a given location.

    Args:
        location: The city and state, for example, San Francisco, CA
    Returns:
        A JSON-encoded string with the location, temperature, and weather condition.
    """
    return json.dumps(
        {
            "location": location,
            "temperature": "68°F",
            "condition": "Sunny",
        }
    )


# Use the tool_runner to automatically handle tool calls
runner = client.beta.messages.tool_runner(
    max_tokens=1024,
    model="claude-opus-5-6",
    tools=[get_weather],
    messages=[
        {"role": "user", "content": "What is the weather in SF?"},
    ],
)
for message in runner:
    print(message)
```

On every iteration, the runner sends an API request. If the response includes a call to one of the given tools, the runner calls the tool and returns the result to the model in the next iteration.

To run the browser use tool or the computer use tool with this SDK, see [Browser and computer use with the SDK toolsets](https://platform.claude.com/docs/en/agents-and-tools/tool-use/browser-use-sdk).

## Message batches

This SDK provides support for [Batch processing](https://platform.claude.com/docs/en/build-with-claude/batch-processing) under `client.messages.batches`.

### Creating a batch

Message Batches takes an array of requests, where each object has a `custom_id` identifier and the same request `params` as the standard Messages API:

```python
client.messages.batches.create(
    requests=[
        {
            "custom_id": "my-first-request",
            "params": {
                "model": "claude-opus-5-6",
                "max_tokens": 1024,
                "messages": [{"role": "user", "content": "Hello, world"}],
            },
        },
        {
            "custom_id": "my-second-request",
            "params": {
                "model": "claude-opus-5-6",
                "max_tokens": 1024,
                "messages": [{"role": "user", "content": "Hi again, friend"}],
            },
        },
    ]
)
```

### Getting results from a batch

Once a Message Batch has been processed, indicated by `.processing_status == 'ended'`, you can access the results with `.batches.results()`:

```python
client = anthropic.Anthropic()
batch_id = "batch_abc123"
result_stream = client.messages.batches.results(batch_id)
for entry in result_stream:
    if entry.result.type == "succeeded":
        print(entry.result.message.content)
```

## File uploads

Request parameters that correspond to file uploads can be passed in many different forms:

* A `PathLike` object (for example, `pathlib.Path`)
* A tuple of `(filename, content, content_type)`
* A `BinaryIO` file-like object

```python
from pathlib import Path
from anthropic import Anthropic

client = Anthropic()

# Upload using a file path
client.files.upload(
    file=Path("/path/to/file"),
)

# Upload using bytes
client.files.upload(
    file=("file.txt", b"my bytes", "text/plain"),
)
```

The async client uses the exact same interface. If you pass a `PathLike` instance, the file contents are read asynchronously automatically.

## Handling errors

The SDK raises a subclass of `anthropic.APIError` when it can’t connect to the API or when the API returns an error response (4xx or 5xx). [SDK error types](https://platform.claude.com/docs/en/api/errors#sdk-error-types) lists the classes, and [Handle errors](https://platform.claude.com/docs/en/api/handle-errors) shows how to catch them.

Two of the classes hold more detail on a failure:

| Class | Raised when | Where the detail is |
| ----- | ----- | ----- |
| `APIConnectionError` | The SDK can’t reach the API, or the request times out (the subclass `APITimeoutError`) | `__cause__` holds the underlying exception |
| `APIStatusError` | The API returns an error response | `status_code` holds the status, and `response` holds the raw `httpx2.Response` with its headers |

## Request IDs

Most methods, such as `client.messages.create()`, return an object with a `_request_id` property. The SDK sets it from the `request-id` response header. Include it when you report a request to Anthropic.

```python
message = client.messages.create(
    max_tokens=1024,
    messages=[{"role": "user", "content": "Hello, Claude"}],
    model="claude-opus-5-6",
)
print(message._request_id)  # for example, req_018EeWyXxfu5pfWkrYcMdjWG
```

Despite the `_` prefix, `_request_id` is public. Unless documented otherwise, other properties, methods, and modules with an `_` prefix are private.

Read `_request_id` on the top-level object. On a nested object or a message built from a stream, reading it raises `AttributeError`. In a `with client.messages.stream(...) as stream` block, read `stream.request_id` instead. For `stream=True`, errors, and other results, see the [Request ID](https://platform.claude.com/docs/en/api/errors#request-id) section of the API errors page.

## Retries

By default, the SDK retries certain errors up to two times (three attempts in all). It retries connection errors, timeouts, 408 Request Timeout, 409 Conflict, 429 Too Many Requests, and 5xx server errors.

If a response has an `x-should-retry` header (`true` or `false`), the SDK follows it instead of the status. Between attempts, the SDK waits as long as the `retry-after` header says, or it uses a short exponential backoff.

Use the `max_retries` option to configure or disable retries:

```python
# Configure the default for all requests:
client = Anthropic(
    max_retries=0,  # default is 2
)

# Or, configure per-request:
client.with_options(max_retries=5).messages.create(
    max_tokens=1024,
    messages=[{"role": "user", "content": "Hello, Claude"}],
    model="claude-opus-5-6",
)
```

## Timeouts

By default, non-streaming requests time out after 10 minutes. You can configure this with a `timeout` option, which accepts a float or an `httpx2.Timeout` object:

```python
import httpx2
from anthropic import Anthropic

# Configure the default for all requests:
client = Anthropic(
    timeout=20.0,  # 20 seconds (default is 10 minutes)
)

# More granular control:
client = Anthropic(
    timeout=httpx2.Timeout(60.0, read=5.0, write=10.0, connect=2.0),
)

# Override per-request:
client.with_options(timeout=5.0).messages.create(
    max_tokens=1024,
    messages=[{"role": "user", "content": "Hello, Claude"}],
    model="claude-opus-5-6",
)
```

On timeout, the SDK raises an `APITimeoutError`.

Note that requests that time out are [retried twice by default](https://platform.claude.com/docs/en/cli-sdks-libraries/sdks/python#retries).

By default, a stream that has started fails after 5 minutes with no data. To change that limit, pass `timeout` to `with_options()` for the streaming request (`None` for no limit). A `timeout` set on the client also changes the limit for non-streaming requests.

## Long requests

<Warning>
  Consider using the [streaming Messages API](https://platform.claude.com/docs/en/cli-sdks-libraries/sdks/python#streaming-responses) for longer-running requests.
</Warning>

Avoid setting a large `max_tokens` value without using streaming. Some networks might drop idle connections after a certain period of time, which can cause the request to fail or [time out](https://platform.claude.com/docs/en/cli-sdks-libraries/sdks/python#timeouts) without receiving a response from Anthropic.

The SDK raises a `ValueError` if a non-streaming request is expected to take longer than approximately 10 minutes. Passing `stream=True` or overriding the `timeout` option at the client or request level disables this error.

An expected request latency longer than the [timeout](https://platform.claude.com/docs/en/cli-sdks-libraries/sdks/python#timeouts) for a non-streaming request will result in the client ending the connection and retrying without receiving a response.

The SDK sets a [TCP socket keep-alive](https://tldp.org/HOWTO/TCP-Keepalive-HOWTO/overview.html) option to reduce the impact of idle connection timeouts on some networks. This can be overridden by passing a custom `http_client` option to the client.

## Auto-pagination

List methods in the Claude API are paginated. You can use the `for` syntax to iterate through items across all pages:

```python
client = Anthropic()

all_batches = []
# Automatically fetches more pages as needed.
for batch in client.messages.batches.list(limit=20):
    all_batches.append(batch)
print(all_batches)
```

For async iteration:

```python
async def main() -> None:
    all_batches = []
    async for batch in client.messages.batches.list(limit=20):
        all_batches.append(batch)
    print(all_batches)


asyncio.run(main())
```

Alternatively, you can use the `.has_next_page()`, `.next_page_info()`, or `.get_next_page()` methods for more granular control working with pages:

```python
first_page = await client.messages.batches.list(limit=20)

if first_page.has_next_page():
    print(
        f"will fetch next page using these details: {first_page.next_page_info()}"
    )
    next_page = await first_page.get_next_page()
    print(f"number of items on the next page: {len(next_page.data)}")

# Remove `await` for non-async usage.
```

Or work directly with the returned data:

```python
first_page = await client.messages.batches.list(limit=20)

print(f"next page cursor: {first_page.last_id}")
for batch in first_page.data:
    print(batch.id)

# Remove `await` for non-async usage.
```

## Default headers

The SDK automatically sends the `anthropic-version` header set to the API version for this major version of the SDK (see [Semantic versioning](https://platform.claude.com/docs/en/cli-sdks-libraries/sdks/python#semantic-versioning)).

If you need to, you can override it by setting default headers on the client object or per-request.

<Warning>
  Overriding default headers might result in incorrect types and other unexpected or undefined behavior in the SDK.
</Warning>

```python
# Set default headers for all requests on the client
client = Anthropic(
    default_headers={"anthropic-version": "My-Custom-Value"},
)

# Or override per-request
client.messages.with_raw_response.create(
    max_tokens=1024,
    messages=[{"role": "user", "content": "Hello, Claude"}],
    model="claude-opus-5-6",
    extra_headers={"anthropic-version": "My-Custom-Value"},
)
```

## Type system

### Request parameters

Nested request parameters are [TypedDicts](https://docs.python.org/3/library/typing.html#typing.TypedDict). Responses are [Pydantic models](https://docs.pydantic.dev), which also have helper methods for things such as serializing back into JSON ([Pydantic `v1`](https://docs.pydantic.dev/1.10/usage/models/), [Pydantic `v2`](https://docs.pydantic.dev/latest/concepts/serialization/)).

Typed requests and responses provide auto-complete and documentation within your editor. If you’d like to see type errors in VS Code to help catch bugs earlier, set `python.analysis.typeCheckingMode` to `basic`.

### Response models

To convert a Pydantic model to a dictionary, use the helper methods:

```python
message = client.messages.create(...)

# Convert to JSON string
json_str = message.to_json()

# Convert to dictionary
data = message.to_dict()
```

### Handling null versus missing fields

A documented response field is `None` when it’s `null` and when the API didn’t return it (missing). To tell the two apart, check `model_fields_set`:

```python
client = Anthropic()

response = client.messages.create(
    model="claude-opus-5-6",
    max_tokens=1024,
    messages=[{"role": "user", "content": "Hello"}],
)
if response.stop_sequence is None:
    if "stop_sequence" not in response.model_fields_set:
        print("field was not in the response")
    else:
        print("field was null")
```

## Advanced usage

### Accessing raw response data (for example, headers)

To access the raw HTTP response, call a method through the `.with_raw_response` property of a resource or of the client. This is useful for accessing response headers or other metadata:

```python
client = Anthropic()

response = client.messages.with_raw_response.create(
    max_tokens=1024,
    messages=[{"role": "user", "content": "Hello, Claude"}],
    model="claude-opus-5-6",
)

print(response.headers.get("request-id"))
message = (
    response.parse()
)  # get the object that `messages.create()` would have returned
print(message.content)
```

These methods return an `APIResponse` object, whose `.http_response` attribute holds the `httpx2.Response`. On the async client they return an `AsyncAPIResponse`, and you must await `.parse()`, `.read()`, `.text()`, and `.json()`.

### Streaming response body

To stream the response body yourself, use `.with_streaming_response` as a context manager:

```python
with client.messages.with_streaming_response.create(
    max_tokens=1024,
    messages=[{"role": "user", "content": "Hello, Claude"}],
    model="claude-opus-5-6",
) as response:
    print(response.headers.get("request-id"))

    for line in response.iter_lines():
        print(line)
```

The context manager is required so that the response is reliably closed.

`.with_streaming_response` reads the body only when you call a method such as one of these:

* **All at once:** `.read()`, `.text()`, or `.json()`
* **In pieces:** `.iter_bytes()`, `.iter_text()`, or `.iter_lines()`
* **As the object that the method returns:** `.parse()`

In the async client, use `async with`, loop over the `iter_` methods with `async for`, and await the others.

By contrast, `.with_raw_response` reads the full body when you make the request, unless the method streams its result, as with `stream=True`. To stream Claude’s output as events, see the [Streaming responses](https://platform.claude.com/docs/en/cli-sdks-libraries/sdks/python#streaming-responses) section.

### Logging

The SDK uses the standard library `logging` module.

You can enable logging by setting the environment variable `ANTHROPIC_LOG` to `debug` or `info`. At `info`, the SDK logs a line for each request. At `debug`, it also logs request bodies, so your prompts appear in your logs. Debug logs can include credentials, so keep those logs private.

The following command sets the level to `debug`:

```bash
export ANTHROPIC_LOG=debug
```

### OpenTelemetry tracing

When your application registers an OpenTelemetry tracer provider, the SDK emits a span for each request that it sends. To send the spans to your observability platform, see [Set up OpenTelemetry with the Anthropic SDK](https://platform.claude.com/docs/en/manage-claude/opentelemetry/sdk).

### Making custom/undocumented requests

This library is typed for convenient access to the documented API. If you need to access undocumented endpoints, parameters, or response properties, the library can still be used.

#### Undocumented endpoints

To make requests to undocumented endpoints, you can use `client.get`, `client.post`, and other HTTP verbs. Options on the client, such as retries, are respected when making these requests.

```python
import httpx2

response = client.post(
    "/foo",
    cast_to=httpx2.Response,
    body={"my_param": True},
)

print(response.json())
```

#### Undocumented request parameters

If you want to explicitly send an extra parameter, you can do so with the `extra_query`, `extra_body`, and `extra_headers` request options.

<Warning>
  The `extra_` parameters override documented parameters of the same name. For security reasons, use these methods only with trusted input data.
</Warning>

#### Undocumented response properties

To access undocumented response properties, you can access the extra fields such as `response.unknown_prop`. You can also get all extra fields on the Pydantic model as a dict with `response.model_extra`.

### Configuring the HTTP client

The SDK sends requests with [httpx2](https://httpx2.pydantic.dev), an API-compatible fork of `httpx`. To customize the HTTP client, including proxies and transports, pass your own [httpx2 client](https://httpx2.pydantic.dev/api/#client) as `http_client`:

```python
from anthropic import Anthropic, DefaultHttpxClient

client = Anthropic(
    # Or use the `ANTHROPIC_BASE_URL` env var
    base_url="http://my.test.server.example.com:8083",
    http_client=DefaultHttpxClient(
        proxy="http://my.test.proxy.example.com",
    ),
)
```

If you pass both `proxy` and `transport` to `DefaultHttpxClient`, requests go through the proxy and don’t use the transport.

You can also customize the client on a per-request basis by using `with_options()`:

```python
client.with_options(http_client=DefaultHttpxClient(...))
```

<Note>
  Use `DefaultHttpxClient` and `DefaultAsyncHttpxClient` instead of raw `httpx2.Client` and `httpx2.AsyncClient` to ensure the SDK’s default configuration (such as timeouts and connection limits) is preserved. The `http_client` argument must be an `httpx2` client. Passing a client from the separate `httpx` package raises a `TypeError`.
</Note>

Tracing and mocking tools that patch `httpx` itself, such as OpenTelemetry’s `HTTPXClientInstrumentor`, Sentry’s `httpx` integration, `respx`, or `pytest-httpx`, do not see the SDK’s requests by default. To use them, call `httpx2.alias_httpx()` once at startup, before anything imports `httpx`. This makes `import httpx` resolve to `httpx2` for the whole process.

In `pytest`, a call in `conftest.py` runs too late for `respx` and `pytest-httpx` because their plugins import `httpx` first. Call `httpx2.alias_httpx()` in a module of your own, and run `python -m pytest -p <module>` to load that module first.

### Managing HTTP resources

By default the library closes underlying HTTP connections whenever the client is [garbage collected](https://docs.python.org/3/reference/datamodel.html#object.__del__). You can manually close the client using the `.close()` method if you want to, or with a context manager that closes when exiting.

```python
with Anthropic() as client:
    message = client.messages.create(...)

# HTTP client is automatically closed
```

## Beta features

Beta features let you try new functionality and give early feedback. You can check the availability of all of Claude’s capabilities and tools in the [Features overview](https://platform.claude.com/docs/en/build-with-claude/overview).

You can access most beta API features through the `beta` property of the client. To enable a particular beta feature, you need to add the appropriate [beta header](https://platform.claude.com/docs/en/api/beta-headers) to the `betas` field when creating a message.

For example, to enable [context editing](https://platform.claude.com/docs/en/build-with-claude/context-editing):

```python
client = Anthropic()

response = client.beta.messages.create(
    model="claude-opus-5-6",
    max_tokens=1024,
    messages=[{"role": "user", "content": "Hello, Claude"}],
    betas=["context-management-2025-06-27"],
)
```

## Platform integrations

<Note>
  For detailed platform setup guides with code examples, see:

  * [Amazon Bedrock (`bedrock-mantle`)](https://platform.claude.com/docs/en/build-with-claude/claude-in-amazon-bedrock)
  * [Amazon Bedrock (`bedrock-runtime`)](https://platform.claude.com/docs/en/build-with-claude/claude-on-amazon-bedrock-legacy)
  * [Claude Platform on AWS](https://platform.claude.com/docs/en/build-with-claude/claude-platform-on-aws)
  * [Claude Models on Google Cloud (Google managed)](https://platform.claude.com/docs/en/build-with-claude/claude-models-on-google-cloud/google-managed)
  * [Microsoft Foundry](https://platform.claude.com/docs/en/build-with-claude/claude-in-microsoft-foundry)

  See also [Claude Models on Google Cloud (Anthropic managed)](https://platform.claude.com/docs/en/build-with-claude/claude-models-on-google-cloud/anthropic-managed).
</Note>

All six client classes are included in the base `anthropic` package:

| Provider | Client | Extra dependencies |
| ----- | ----- | ----- |
| Claude Models on Google Cloud (Google managed) | `from anthropic import AnthropicVertex` | `pip install "anthropic[vertex]"` |
| Bedrock | `from anthropic import AnthropicBedrockMantle` | `pip install "anthropic[bedrock]"` |
| Bedrock (`bedrock-runtime` path) | `from anthropic import AnthropicBedrock` | `pip install "anthropic[bedrock]"` |
| Claude Platform on AWS | `from anthropic import AnthropicAWS` | `pip install "anthropic[aws]"` |
| Claude Models on Google Cloud (Anthropic managed) | `from anthropic import AnthropicGoogleCloud` | `pip install "anthropic[google_cloud]"` |
| Foundry | `from anthropic import AnthropicFoundry` | None |

The `AnthropicAWS` client is in beta. Pass `workspace_id` to the constructor or set the `ANTHROPIC_AWS_WORKSPACE_ID` environment variable. The `AnthropicGoogleCloud` client is also in beta. Pass `workspace_id` to the constructor or set the `ANTHROPIC_GOOGLE_CLOUD_WORKSPACE_ID` environment variable. See [Project, location, and workspace resolution](https://platform.claude.com/docs/en/build-with-claude/claude-models-on-google-cloud/anthropic-managed#project-location-and-workspace-resolution) for how the client resolves the workspace ID.

Use `AnthropicBedrockMantle` with the `bedrock-mantle` endpoint, and `AnthropicBedrock` with the `InvokeModel` API on the `bedrock-runtime` endpoint.

## Semantic versioning

This package generally follows [SemVer](https://semver.org/spec/v2.0.0.html) conventions, though certain backward-incompatible changes may be released as minor versions:

1. Changes that only affect static types, without breaking runtime behavior.
2. Changes to library internals that are technically public but not intended or documented for external use.
3. Changes that aren’t expected to impact the vast majority of users in practice.

Every request to the Claude API uses an API version. With this SDK, your requests use the API version that was current when your SDK’s major version was released, so you move to a new API version by upgrading to a new major version. Version 2.0.0 is the first to use `2026-10-21`. See [Migrating to API version 2026-10-21](https://platform.claude.com/docs/en/api/migration-2026-10-21#upgrade) for how to upgrade.

### Determining the installed version

If you’ve upgraded to the latest version but aren’t seeing new features you were expecting, your Python environment is likely still using an older version. You can determine the version being used at runtime with:

```python
print(anthropic.__version__)
```

## Additional resources

* [GitHub repository](https://github.com/anthropics/anthropic-sdk-python)
* [Python API Reference](https://platform.claude.com/docs/en/api/python)
* [Streaming messages](https://platform.claude.com/docs/en/build-with-claude/streaming)
* [Tool use with Claude](https://platform.claude.com/docs/en/agents-and-tools/tool-use/overview)