---
title: Ruby SDK
url: https://platform.claude.com/docs/en/cli-sdks-libraries/sdks/ruby
description: Install and configure the Anthropic Ruby SDK with Sorbet types, streaming helpers, and connection pooling
---

The Anthropic Ruby library provides convenient access to the Claude API from any Ruby 3.2.0+ application. It ships with comprehensive types and docstrings in YARD, RBS, and RBI. The standard library’s `net/http` is used as the HTTP transport, with connection pooling through the `connection_pool` gem.

<Info>
  This page covers what’s specific to the Ruby SDK. To use Claude’s features, such as tools and structured outputs, see the guides in the [Features overview](https://platform.claude.com/docs/en/build-with-claude/overview). For every API method and parameter, see the [Ruby API Reference](https://platform.claude.com/docs/en/api/ruby).
</Info>

## Installation

Add the gem to your application’s `Gemfile` with Bundler:

```bash
bundle add anthropic
```

## Requirements

Ruby 3.2.0 or higher.

## Usage

```ruby
anthropic = Anthropic::Client.new(
  api_key: ENV["ANTHROPIC_API_KEY"] # This is the default and can be omitted
)

message = anthropic.messages.create(
  max_tokens: 1024,
  messages: [{role: "user", content: "Hello, Claude"}],
  model: Anthropic::Model::CLAUDE_OPUS_5_6
)

message.content.each do |block|
  puts block.text if block.type == :text
end
```

For authentication options, including Workload Identity Federation, see [Authentication](https://platform.claude.com/docs/en/manage-claude/authentication). If your API key is a [personal or service account key](https://platform.claude.com/docs/en/manage-claude/api-keys#key-types) scoped to the organization, set the workspace ID in the `anthropic-workspace-id` request header. For this SDK’s per-request option, see [Select a workspace](https://platform.claude.com/docs/en/manage-claude/api-keys#select-a-workspace) on the Developer API keys page.

If you sign in with `ant auth login`, the SDK doesn’t renew the access token that the sign-in stores. After the token expires, requests fail with an authentication error.

To renew the token, run `ant auth print-credentials --access-token > /dev/null`. If the token has expired or expires within 2 minutes, the command renews it and saves the new one. The redirect keeps the token out of your terminal and logs. The SDK reads the new token on its next request, so you don’t need to restart your application. If the command warns that it couldn’t renew the token, sign in again with `ant auth login`.

## Streaming

The SDK provides support for streaming responses using Server-Sent Events (SSE).

```ruby
anthropic = Anthropic::Client.new
stream = anthropic.messages.stream(
  max_tokens: 1024,
  messages: [{role: "user", content: "Hello, Claude"}],
  model: Anthropic::Model::CLAUDE_OPUS_5_6
)

stream.each do |message|
  puts(message.type)
end
```

### Streaming helpers

This library provides several conveniences for streaming messages, for example:

```ruby
anthropic = Anthropic::Client.new
stream = anthropic.messages.stream(
  max_tokens: 1024,
  messages: [{role: :user, content: "Say hello there!"}],
  model: Anthropic::Model::CLAUDE_OPUS_5_6
)

stream.text.each do |text|
  print(text)
end
```

Streaming with `anthropic.messages.stream(...)` exposes various helpers including accumulation and SDK-specific events.

## Input schema and tool calling

The SDK provides helper mechanisms to define structured data classes for tools and let Claude automatically run them. For detailed documentation on tool use patterns including the tool runner, see [Tool runner (SDK)](https://platform.claude.com/docs/en/agents-and-tools/tool-use/tool-runner).

```ruby
anthropic = Anthropic::Client.new
class CalculatorInput < Anthropic::BaseModel
  required :lhs, Float
  required :rhs, Float
  required :operator, Anthropic::InputSchema::EnumOf[:+, :-, :*, :/]
end

class Calculator < Anthropic::BaseTool
  input_schema CalculatorInput

  def call(expr)
    case expr.operator
    when :+ then expr.lhs + expr.rhs
    when :- then expr.lhs - expr.rhs
    when :* then expr.lhs * expr.rhs
    when :/ then expr.lhs / expr.rhs
    else raise ArgumentError, "Unsupported operator: #{expr.operator}"
    end
  end
end

# Automatically handles tool execution loop
anthropic.beta.messages.tool_runner(
  model: Anthropic::Model::CLAUDE_OPUS_5_6,
  max_tokens: 1024,
  messages: [{role: "user", content: "What's 15 * 7?"}],
  tools: [Calculator.new]
).each_message { |message| puts message.content }
```

## Structured outputs

For a first example, see [Structured outputs](https://platform.claude.com/docs/en/build-with-claude/structured-outputs). For more options, see [Ruby SDK helpers](https://platform.claude.com/docs/en/build-with-claude/structured-outputs/sdk-helpers#ruby).

## Handling errors

The SDK raises a subclass of `Anthropic::Errors::APIError` when it can’t connect to the API or when the API returns an error response (4xx or 5xx). [SDK error types](https://platform.claude.com/docs/en/api/errors#sdk-error-types) lists the classes, and [Handle errors](https://platform.claude.com/docs/en/api/handle-errors) shows how to rescue them.

To see why a connection failed or timed out, read `cause` on the `Anthropic::Errors::APIConnectionError` or its subclass `APITimeoutError`. `cause` holds the underlying exception.

## Retries

By default, the SDK retries certain errors up to two times (three attempts in all). It retries connection errors, timeouts, 408 Request Timeout, 409 Conflict, 429 Too Many Requests, and 5xx server errors.

If a response has an `x-should-retry` header (`true` or `false`), the SDK follows it instead of the status. Between attempts, the SDK waits as long as the `retry-after` header says, or it uses a short exponential backoff.

Use the `max_retries` option to configure or disable retries:

```ruby
# Configure the default for all requests:
anthropic = Anthropic::Client.new(
  max_retries: 0 # default is 2
)

# Or, configure per-request:
anthropic.messages.create(
  max_tokens: 1024,
  messages: [{role: "user", content: "Hello, Claude"}],
  model: :"claude-opus-5-6",
  request_options: {max_retries: 5}
)
```

## Timeouts

By default, non-streaming requests time out after 10 minutes. You can use the `timeout` option to configure this:

```ruby
# Configure the default for all requests:
anthropic = Anthropic::Client.new(
  timeout: 20 # 20 seconds (default is 10 minutes)
)

# Or, configure per-request:
anthropic.messages.create(
  max_tokens: 1024,
  messages: [{role: "user", content: "Hello, Claude"}],
  model: :"claude-opus-5-6",
  request_options: {timeout: 5}
)
```

On timeout, `Anthropic::Errors::APITimeoutError` is raised.

Note that requests that time out are retried by default.

By default, a stream that has started fails after 5 minutes with no data. To change that limit, set `stream_idle_timeout` (in seconds, or `nil` for no limit) on the client or in `request_options`. A `timeout` set either way also ends any stream that runs longer than that.

## Pagination

List methods in the Claude API are paginated.

This library provides auto-paginating iterators with each list response, so you do not have to request successive pages manually:

```ruby
anthropic = Anthropic::Client.new
page = anthropic.messages.batches.list(limit: 20)

# Fetch single item from page.
batch = page.data[0]
puts(batch.id)

# Automatically fetches more pages as needed.
page.auto_paging_each do |batch|
  puts(batch.id)
end
```

Alternatively, you can use the `#next_page?` and `#next_page` methods for more granular control working with pages.

```ruby
anthropic = Anthropic::Client.new
page = anthropic.messages.batches.list(limit: 20)
loop do
  page.data&.each { |batch| puts(batch.id) }
  break unless page.next_page?
  page = page.next_page
end
```

## File uploads

Request parameters that correspond to file uploads can be passed as raw contents, a [`Pathname`](https://rubyapi.org/3.2/o/pathname) instance, [`StringIO`](https://rubyapi.org/3.2/o/stringio), or more.

```ruby
anthropic = Anthropic::Client.new
require "pathname"

# Use `Pathname` to send the file name, avoid paging a large file into memory, or both:
file_metadata = anthropic.files.upload(file: Pathname("/path/to/file"))

# Alternatively, pass file contents or a `StringIO` directly:
file_metadata = anthropic.files.upload(file: File.read("/path/to/file"))

# Or, to control the file name, the content type, or both:
file = Anthropic::FilePart.new(File.read("/path/to/file"), filename: "/path/to/file", content_type: "...")
file_metadata = anthropic.files.upload(file: file)

puts(file_metadata.id)
```

Note that you can also pass a raw `IO` descriptor, but this disables retries, as the library can’t determine whether the descriptor is a file or pipe (which cannot be rewound).

## Sorbet

This library provides comprehensive [RBI](https://sorbet.org/docs/rbi) definitions, and has no dependency on sorbet-runtime.

You can provide typesafe request parameters as follows:

```ruby
anthropic = Anthropic::Client.new
anthropic.messages.create(
  max_tokens: 1024,
  messages: [Anthropic::MessageParam.new(role: "user", content: "Hello, Claude")],
  model: Anthropic::Model::CLAUDE_OPUS_5_6
)
```

Or, equivalently:

```ruby
anthropic = Anthropic::Client.new
# Hashes work, but are not typesafe:
anthropic.messages.create(
  max_tokens: 1024,
  messages: [{role: "user", content: "Hello, Claude"}],
  model: Anthropic::Model::CLAUDE_OPUS_5_6
)

# You can also splat a full Params class:
params = Anthropic::MessageCreateParams.new(
  max_tokens: 1024,
  messages: [Anthropic::MessageParam.new(role: "user", content: "Hello, Claude")],
  model: Anthropic::Model::CLAUDE_OPUS_5_6
)
anthropic.messages.create(**params)
```

### Enums

Because this library does not depend on `sorbet-runtime`, it cannot provide [`T::Enum`](https://sorbet.org/docs/tenum) instances. Instead, the SDK provides “tagged symbols,” which are always primitives at runtime:

```ruby
# :auto
puts(Anthropic::MessageCreateParams::ServiceTier::AUTO)

# Revealed type: `T.all(Anthropic::MessageCreateParams::ServiceTier, Symbol)`
T.reveal_type(Anthropic::MessageCreateParams::ServiceTier::AUTO)
```

Enum parameters have a “relaxed” type, so you can either pass in enum constants or their literal value:

```ruby
anthropic = Anthropic::Client.new
# Using the enum constants preserves the tagged type information:
anthropic.messages.create(
  max_tokens: 1024,
  messages: [{role: "user", content: "Hello, Claude"}],
  model: Anthropic::Model::CLAUDE_OPUS_5_6,
  service_tier: Anthropic::MessageCreateParams::ServiceTier::AUTO
)

# Literal values are also permissible:
anthropic.messages.create(
  max_tokens: 1024,
  messages: [{role: "user", content: "Hello, Claude"}],
  model: :"claude-opus-5-6",
  service_tier: :auto
)
```

## BaseModel

All parameter and response objects inherit from `Anthropic::Internal::Type::BaseModel`, which provides several conveniences, including:

1. Access to all fields, including unknown ones, with `obj[:prop]` syntax. Pattern matching, such as `obj => {prop: prop}`, can destructure known fields.

2. Structural equivalence for equality. If two API calls return the same values, comparing the responses with `==` returns true.

3. Pretty-printing of both instances and the classes themselves.

4. Helpers such as `#to_h`, `#deep_to_h`, `#to_json`, and `#to_yaml`.

## Concurrency and connection pooling

The `Anthropic::Client` instances are threadsafe, but are only fork-safe when there are no in-flight HTTP requests.

Each instance of `Anthropic::Client` has its own HTTP connection pool with a default size of 99. As such, the recommendation is to create the client once for each application in most settings.

When all available connections from the pool are checked out, requests wait for a new connection to become available, with queue time counting toward the request timeout.

Unless otherwise specified, other classes in the SDK do not have locks protecting their underlying data structure.

## OpenTelemetry tracing

When your application registers an OpenTelemetry tracer provider, the SDK emits a span for each request that it sends. To send the spans to your observability platform, see [Set up OpenTelemetry with the Anthropic SDK](https://platform.claude.com/docs/en/manage-claude/opentelemetry/sdk).

## Making custom or undocumented requests

### Undocumented properties

You can send undocumented parameters to any endpoint, and read undocumented response properties, as follows:

<Warning>
  The `extra_` parameters of the same name override the documented parameters. For security reasons, use these methods only with trusted input data.
</Warning>

```ruby
anthropic = Anthropic::Client.new
value = "example"
message =
  anthropic.messages.create(
    max_tokens: 1024,
    messages: [{role: "user", content: "Hello, Claude"}],
    model: :"claude-opus-5-6",
    request_options: {
      extra_query: {my_query_parameter: value},
      extra_body: {my_body_parameter: value},
      extra_headers: {"my-header": value}
    }
  )

puts(message[:my_undocumented_property])
```

### Undocumented request parameters

If you want to explicitly send an extra parameter, you can do so with `extra_query`, `extra_body`, and `extra_headers` under `request_options:` when making a request, as seen in the previous examples.

### Undocumented endpoints

To make requests to undocumented endpoints while retaining the benefit of authentication, retries, and so on, you can make requests using `anthropic.request`, as follows:

```ruby
response = anthropic.request(
  method: :post,
  path: '/undocumented/endpoint',
  query: {"dog": "woof"},
  headers: {"useful-header": "interesting-value"},
  body: {"hello": "world"}
)
```

## Platform integrations

<Note>
  For detailed platform setup guides with code examples, see:

  * [Amazon Bedrock (`bedrock-mantle`)](https://platform.claude.com/docs/en/build-with-claude/claude-in-amazon-bedrock)
  * [Amazon Bedrock (`bedrock-runtime`)](https://platform.claude.com/docs/en/build-with-claude/claude-on-amazon-bedrock-legacy)
  * [Claude Platform on AWS](https://platform.claude.com/docs/en/build-with-claude/claude-platform-on-aws)
  * [Claude Models on Google Cloud (Google managed)](https://platform.claude.com/docs/en/build-with-claude/claude-models-on-google-cloud/google-managed)
  * [Microsoft Foundry](https://platform.claude.com/docs/en/build-with-claude/claude-in-microsoft-foundry)

  See also [Claude Models on Google Cloud (Anthropic managed)](https://platform.claude.com/docs/en/build-with-claude/claude-models-on-google-cloud/anthropic-managed).
</Note>

The Ruby SDK supports the following platforms:

* **Claude Models on Google Cloud (Google managed):** `Anthropic::VertexClient`. Requires the `googleauth` gem.
* **Bedrock:** `Anthropic::BedrockMantleClient`, or `Anthropic::BedrockClient` for the `bedrock-runtime` path. `Anthropic::BedrockMantleClient` requires the `aws-sdk-core` gem; `Anthropic::BedrockClient` requires the `aws-sdk-bedrockruntime` gem.
* **Claude Platform on AWS:** Part of the main `anthropic` gem (requires the `aws-sdk-core` gem). Provides `Anthropic::AWSClient`. Pass `workspace_id:` to the constructor or set the `ANTHROPIC_AWS_WORKSPACE_ID` environment variable (see [Workspaces](https://platform.claude.com/docs/en/build-with-claude/claude-platform-on-aws#workspaces)). Available in beta.
* **Foundry:** Part of the main `anthropic` gem. Provides `Anthropic::FoundryClient`. Pass `resource:` and `api_key:` (or `azure_ad_token_provider:` for Microsoft Entra ID) to the constructor, or set the `ANTHROPIC_FOUNDRY_RESOURCE` and `ANTHROPIC_FOUNDRY_API_KEY` environment variables.

Use `Anthropic::BedrockMantleClient` with the `bedrock-mantle` endpoint, and `Anthropic::BedrockClient` with the `InvokeModel` API on the `bedrock-runtime` endpoint.

The Ruby SDK also supports Claude Models on Google Cloud (Anthropic managed) through `Anthropic::GoogleCloudClient`. This client is in beta. It ships in the main `anthropic` gem and needs the `googleauth` gem. Pass `workspace_id:` to the constructor or set the `ANTHROPIC_GOOGLE_CLOUD_WORKSPACE_ID` environment variable. See [Project, location, and workspace resolution](https://platform.claude.com/docs/en/build-with-claude/claude-models-on-google-cloud/anthropic-managed#project-location-and-workspace-resolution) for how the client resolves the workspace ID.

## Semantic versioning

This package follows [SemVer](https://semver.org/spec/v2.0.0.html) conventions.

This package considers improvements to the (non-runtime) `*.rbi` and `*.rbs` type definitions to be non-breaking changes.

Every request to the Claude API uses an API version. With this SDK, your requests use the API version that was current when your SDK’s major version was released, so you move to a new API version by upgrading to a new major version. Version 2.0.0 is the first to use `2026-10-21`. See [Migrating to API version 2026-10-21](https://platform.claude.com/docs/en/api/migration-2026-10-21#upgrade) for how to upgrade.

## Additional resources

* [GitHub repository](https://github.com/anthropics/anthropic-sdk-ruby)
* [YARD documentation](https://gemdocs.org/gems/anthropic)
* [Ruby API Reference](https://platform.claude.com/docs/en/api/ruby)
* [Streaming Messages](https://platform.claude.com/docs/en/build-with-claude/streaming)