---
title: Rust SDK
url: https://platform.claude.com/docs/en/cli-sdks-libraries/sdks/rust
description: Install and configure the Anthropic Rust SDK with async calls, typed requests and responses, and streaming helpers
---

The Anthropic Rust library provides convenient access to the Claude API from Rust applications. It’s async, and every request and response has a type.

<Info>
  The Rust SDK is in beta. Minor releases before version 1.0 can include breaking changes.
</Info>

## Installation

Add the SDK and the [Tokio runtime](https://tokio.rs) to your project:

```bash
cargo add anthropic
cargo add tokio --features macros,rt-multi-thread
```

## Requirements

Rust 1.94.1 or later. The code samples in these docs are written for the latest stable version.

## Usage

```rust
use anthropic::{
    Client,
    types::messages::{MessageCreateParams, MessageParam, Model},
};

#[tokio::main]
async fn main() -> anthropic::Result<()> {
    let client = Client::from_env()?;

    let params = MessageCreateParams::builder()
        .model(Model::ClaudeOpus5_6)
        .max_tokens(1024)
        .messages([MessageParam::user("Hello, Claude")])
        .build();
    let message = client.messages().create(params).await?;
    println!("{}", message.text());
    Ok(())
}
```

To configure the client in code, use `ClientBuilder::from_env()`:

```rust
let client = ClientBuilder::from_env()
    .api_key("my-anthropic-api-key")
    .build()?;
```

For authentication options, including Workload Identity Federation, see [Authentication](https://platform.claude.com/docs/en/manage-claude/authentication). If your API key is a [personal or service account key](https://platform.claude.com/docs/en/manage-claude/api-keys#key-types) scoped to the organization, set the workspace ID in the `anthropic-workspace-id` request header. For this SDK’s per-request option, see [Select a workspace](https://platform.claude.com/docs/en/manage-claude/api-keys#select-a-workspace) on the Developer API keys page.

### Access tokens

To send your own access tokens, for example to a gateway behind your company’s sign-in, pass the client builder’s `credentials()` an async function that fetches one. The client caches the token and refreshes it before it expires or after a 401 response. This example uses the [`oauth2` crate](https://docs.rs/oauth2):

```rust
// cargo add anyhow oauth2
use anthropic::{ClientBuilder, credentials::AccessToken};
use oauth2::{
    ClientId, ClientSecret, TokenResponse, TokenUrl,
    basic::BasicClient,
    reqwest::{self, redirect},
};

#[tokio::main]
async fn main() -> anyhow::Result<()> {
    let token_url = TokenUrl::new("https://auth.example.com/oauth/token".into())?;
    let oauth = BasicClient::new(ClientId::new("my-client-id".into()))
        .set_client_secret(ClientSecret::new("my-client-secret".into()))
        .set_token_uri(token_url);
    // Don't send the client secret on to another address
    let http = reqwest::Client::builder()
        .redirect(redirect::Policy::none())
        .build()?;

    let client = ClientBuilder::from_env()
        .base_url("https://gateway.example.com")
        .credentials(async move || {
            let request = oauth.exchange_client_credentials();
            let token = request.request_async(&http).await?;
            let access_token = AccessToken::new(token.access_token().secret());
            anyhow::Ok(match token.expires_in() {
                Some(lifetime) => access_token.expires_in(lifetime),
                None => access_token,
            })
        })
        .build()?;
    Ok(())
}
```

### Request parameters

`builder()` has a method for each parameter. If you leave out a required one, your code doesn’t compile:

```rust
let question = MessageParam::user("Hello, Claude");
let params = MessageCreateParams::builder()
    .model(Model::ClaudeOpus5_6)
    .max_tokens(1024)
    .messages([question])
    .system("Be brief.")
    .thinking(ThinkingConfigAdaptive::new())
    .output_config(OutputConfig::new().effort(EffortLevel::High))
    .build();
let message = client.messages().create(params).await?;
```

### Content blocks

`text()` returns a reply’s text. To read other content, match on its blocks:

```rust
let message = client.messages().create(params).await?;
for block in &message.content {
    match block {
        ContentBlock::Thinking(block) => println!("Thinking: {}", block.thinking),
        ContentBlock::Text(block) => println!("{}", block.text),
        _ => {}
    }
}
```

### Conversations

To continue a conversation, add the reply and your next message to the parameters:

```rust
let reply = client.messages().create(&params).await?;
let params = params
    .add_message(reply)
    .add_message(MessageParam::user("Tell me more."));
let reply = client.messages().create(&params).await?;
```

### Images and documents

Create images and documents from bytes, a URL, base64 data, or an [uploaded file](https://platform.claude.com/docs/en/cli-sdks-libraries/sdks/rust#file-uploads):

```rust
let chart = tokio::fs::read("chart.png").await?;
let question = MessageParam::user([
    ImageBlockParam::from_bytes(chart, Base64ImageSourceMediaType::Png).into(),
    ImageBlockParam::from_url("https://example.com/photo.jpg").into(),
    ImageBlockParam::from_base64("iVBORw0KGgo=", Base64ImageSourceMediaType::Png).into(),
    DocumentBlockParam::from_file_id("file_abc123").into(),
    ContentBlockParam::text("How do these compare?"),
]);
```

## Streaming

`create_stream()` returns events as they arrive. Call `accumulate()` before `.await` to also build the message:

```rust
let mut stream = client.messages().create_stream(params).accumulate().await?;
while let Some(event) = stream.try_next().await? {
    if let Some(text) = event.text_delta() {
        print!("{text}");
    }
}
let message = stream.final_message().await?;
println!("\n{} output tokens", message.usage.output_tokens);
```

To cancel a stream, or any other request that hasn’t finished, drop it.

Use streaming for replies with a large `max_tokens` value, because the SDK returns an error if they aren’t streamed. To get only the finished message, skip the loop:

```rust
let params = MessageCreateParams::builder()
    .model(Model::ClaudeOpus5_6)
    .max_tokens(64_000)
    .messages([question])
    .build();
let stream = client.messages().create_stream(params).accumulate().await?;
let message = stream.final_message().await?;
```

## Tool use

Define a tool’s input as a Rust type instead of writing a JSON schema by hand. [`schemars`](https://docs.rs/schemars) derives the schema from the type and its doc comments, and `parse_input()` gives you each tool call’s input as that type:

```rust
// cargo add anthropic schemars serde --features anthropic/schemars,serde/derive
#[derive(serde::Deserialize, schemars::JsonSchema)]
struct GetWeather {
    /// The city to look up
    city: String,
}

#[tokio::main]
async fn main() -> anthropic::Result<()> {
    let client = Client::from_env()?;

    let tool = Tool::for_type::<GetWeather>("get_weather").description("Get the weather in a city");
    let question = MessageParam::user("What's the weather in Paris?");
    let mut params = MessageCreateParams::builder()
        .model(Model::ClaudeOpus5_6)
        .max_tokens(1024)
        .add_tool(tool)
        .messages([question])
        .build();
    let mut reply = client.messages().create(&params).await?;

    // Answer tool calls until Claude is done
    while reply.stop_reason == Some(StopReason::ToolUse) {
        let results = reply
            .tool_uses()
            .map(|call| {
                let GetWeather { city } = call.parse_input()?;
                Ok(call.result(format!("It's sunny in {city}")))
            })
            .collect::<anthropic::Result<Vec<_>>>()?;
        params = params
            .add_message(reply)
            .add_message(MessageParam::user(results));
        reply = client.messages().create(&params).await?;
    }
    println!("{}", reply.text());
    Ok(())
}
```

## Structured outputs

With the `schemars` [Cargo feature](https://platform.claude.com/docs/en/cli-sdks-libraries/sdks/rust#cargo-features), `parse()` makes Claude reply with JSON that matches your Rust type, and deserializes it:

```rust
// cargo add anthropic schemars serde --features anthropic/schemars,serde/derive
#[derive(serde::Deserialize, schemars::JsonSchema)]
struct Order {
    product: String,
    /// Unit price in dollars
    price: f64,
}

#[tokio::main]
async fn main() -> anthropic::Result<()> {
    let client = Client::from_env()?;

    let question = MessageParam::user("Extract the order: one notebook for $4.50");
    let params = MessageCreateParams::builder()
        .model(Model::ClaudeOpus5_6)
        .max_tokens(1024)
        .messages([question])
        .build();
    let reply = client.messages().parse::<Order>(params).await?;

    let Order { product, price } = reply.parsed_output?;
    println!("{product}: ${price}");
    Ok(())
}
```

For more on structured outputs, see [Structured outputs](https://platform.claude.com/docs/en/build-with-claude/structured-outputs).

## Handling errors

A failed call returns a `CallError`. Match on `CallError::Api` to handle an [error from the API](https://platform.claude.com/docs/en/api/errors), such as a rate limit:

```rust
match client.messages().create(params).await {
    Ok(message) => println!("{}", message.text()),
    Err(CallError::Api(error)) if error.kind() == ApiErrorKind::RateLimit => {
        eprintln!("Rate limited: {error}");
    }
    Err(error) => return Err(error.into()),
}
```

### Response validation

If a response doesn’t match its type, the call returns a `Decode` error. Call `unvalidated()` on the error to read the response one field at a time:

```rust
match client.messages().create(params).await {
    Ok(message) => println!("{}", message.id),
    Err(CallError::Decode(error)) => {
        eprintln!("{error}");
        if let Some(message) = error.unvalidated::<Message>() {
            println!("{}", message.id()?);
        }
    }
    Err(error) => return Err(error.into()),
}
```

## Retries

By default, the SDK retries certain errors up to two times (three attempts in all). It retries connection errors, timeouts, 408 Request Timeout, 409 Conflict, 429 Too Many Requests, and 5xx server errors.

If a response has an `x-should-retry` header (`true` or `false`), the SDK follows it instead of the status. Between attempts, the SDK waits as long as the `retry-after` header says, or it uses a short exponential backoff.

To avoid duplicate resources, the SDK retries some create methods, such as `client.messages().batches().create()`, only after a 429 or if it can’t connect.

Use `max_retries()` to configure or disable retries:

```rust
// Configure the default for all requests:
let client = ClientBuilder::from_env().max_retries(0).build()?;
// Or, configure per-request:
let message = client.messages().create(params).max_retries(5).await?;
```

## Timeouts

By default, requests time out after 10 minutes. Use `timeout()` to change this for the client or for one request:

```rust
// Configure the default for all requests:
let client = ClientBuilder::from_env()
    .timeout(Duration::from_mins(1))
    .build()?;
// Or, configure per-request:
let message = client
    .messages()
    .create(params)
    .timeout(Duration::from_secs(20))
    .await?;
```

## Pagination

List methods return one page at a time. Use `auto_pager()` to read every item, and the SDK fetches more pages as needed:

```rust
let mut models = client.models().list(ModelListParams::new()).auto_pager();
while let Some(model) = models.try_next().await? {
    println!("{}", model.id);
}
```

## File uploads

Upload a file from disk or from memory, then use its ID in a message:

```rust
// From disk:
let upload = Upload::from_path("report.pdf")
    .await?
    .content_type("application/pdf");
// Or, from memory:
let upload = Upload::from_bytes("Crabs walk sideways.", "notes.txt").content_type("text/plain");

let file = client.files().upload(upload).await?;
let document = DocumentBlockParam::from_file_id(&file.id);
```

## Response headers

Add `with_response()` to a call to get the status, the headers, and the body:

```rust
let response = client.messages().create(params).with_response().await?;
println!("{} {:?}", response.status(), response.headers());
println!("{}", response.into_body().text());
```

## Middleware

Middleware runs your code around each request, for example to log it. For more, see [SDK middleware](https://platform.claude.com/docs/en/cli-sdks-libraries/middleware).

```rust
let log = middleware::from_fn(async |request, next| {
    let response = next.run(request).await?;
    println!("{}", response.status());
    Ok(response)
});
let client = ClientBuilder::from_env().middleware(log).build()?;
```

## Logging

The SDK logs through the [`tracing` crate](https://docs.rs/tracing). To see each request and response, add a subscriber, such as `tracing_subscriber::fmt::init()`, and run your program with `RUST_LOG=anthropic=debug`.

## OpenTelemetry tracing

With the `opentelemetry-0_33` [Cargo feature](https://platform.claude.com/docs/en/cli-sdks-libraries/sdks/rust#cargo-features), the SDK emits a span for each request to the OpenTelemetry tracer provider that your application registers. The [docs.rs reference](https://docs.rs/anthropic) for `telemetry` shows the setup.

## Testing

With the `test-util` [Cargo feature](https://platform.claude.com/docs/en/cli-sdks-libraries/sdks/rust#cargo-features), you can test your code against a mock client. Queue responses on the mock, and check the requests that it recorded:

```rust
use anthropic::{
    transport::mock::MockHttpClient,
    types::messages::{Message, MessageCreateParams, MessageParam, Model},
};

#[tokio::main]
async fn main() -> anthropic::Result<()> {
    let api = MockHttpClient::new();
    api.push_message(Message::mock("Hi!"));

    let question = MessageParam::user("Hello, Claude");
    let params = MessageCreateParams::builder()
        .model(Model::ClaudeOpus5_6)
        .max_tokens(1024)
        .messages([question])
        .build();
    let message = api.client().messages().create(params).await?;

    assert_eq!(message.text(), "Hi!");
    assert_eq!(api.last_request().json()["max_tokens"], 1024);
    Ok(())
}
```

## Beta features

To use a beta API feature, call `client.beta()` with the types in `anthropic::types::beta`, and name the beta with `add_beta()`:

```rust
let question = BetaMessageParam::user("Hello, Claude");
let params = MessageCreateParams::builder()
    .model(Model::ClaudeOpus5_6)
    .max_tokens(1024)
    .messages([question])
    .add_beta(AnthropicBeta::ContextManagement2025_06_27)
    .build();
let message = client.beta().messages().create(params).await?;
```

## Forward compatibility

You can use API features that the SDK has no types for. Send a parameter with `extra_field()`. To read a response field, turn the response into JSON with the `serde_json` crate (`cargo add serde_json`):

```rust
let params = params.extra_field("new_parameter", true);
let message = client.messages().create(params).await?;
let fields = serde_json::to_value(&message)?;
println!("{}", fields["new_field"]); // null if the response has no such field
```

To call an endpoint that the SDK has no method for, use `get()`, `post()`, and the other HTTP methods of the client:

```rust
let body = json!({ "name": "my-widget" });
let widget: Value = client.post("/v1/widgets").json_body(&body).await?;
```

## Platform integrations

The SDK has a client for each cloud platform. Turn on the platform’s [Cargo feature](https://platform.claude.com/docs/en/cli-sdks-libraries/sdks/rust#cargo-features), and import its module from `anthropic::platforms`:

| Platform | Feature | Module |
| ----- | ----- | ----- |
| [Amazon Bedrock (`bedrock-mantle`)](https://platform.claude.com/docs/en/build-with-claude/claude-in-amazon-bedrock) | `bedrock` | `bedrock_mantle` |
| [Amazon Bedrock (`bedrock-runtime`)](https://platform.claude.com/docs/en/build-with-claude/claude-on-amazon-bedrock-legacy) | `bedrock` | `bedrock` |
| [Claude Platform on AWS](https://platform.claude.com/docs/en/build-with-claude/claude-platform-on-aws) | `aws` | `aws` |
| [Claude Models on Google Cloud (Google managed)](https://platform.claude.com/docs/en/build-with-claude/claude-models-on-google-cloud/google-managed) | `vertex` | `vertex` |
| [Claude Models on Google Cloud (Anthropic managed)](https://platform.claude.com/docs/en/build-with-claude/claude-models-on-google-cloud/anthropic-managed) | `google-cloud` | `google_cloud` |
| [Microsoft Foundry](https://platform.claude.com/docs/en/build-with-claude/claude-in-microsoft-foundry) | `foundry` | `foundry` |

For example, with the `vertex` feature:

```rust
use anthropic::platforms::vertex;

#[tokio::main]
async fn main() -> anthropic::Result<()> {
    let client = vertex::ClientBuilder::from_env()
        .region("global")
        .project("my-project")
        .build()?;
    Ok(())
}
```

## Cargo features

To turn a feature on, run `cargo add anthropic --features <feature>`.

| Feature | What it adds |
| ----- | ----- |
| `admin` | The [Admin API](https://platform.claude.com/docs/en/manage-claude/admin-api) |
| `schemars` | JSON schemas derived from your types, for [structured outputs](https://platform.claude.com/docs/en/cli-sdks-libraries/sdks/rust#structured-outputs) |
| `bedrock`, `aws`, `vertex`, `google-cloud`, `foundry` | Clients for [cloud platforms](https://platform.claude.com/docs/en/cli-sdks-libraries/sdks/rust#platform-integrations) |
| `opentelemetry-0_33` | [OpenTelemetry spans](https://platform.claude.com/docs/en/cli-sdks-libraries/sdks/rust#open-telemetry-tracing) |
| `test-util` | A [mock client](https://platform.claude.com/docs/en/cli-sdks-libraries/sdks/rust#testing) for your tests |
| `native-tls` | The system’s TLS library in place of rustls |

The [docs.rs reference](https://docs.rs/anthropic) lists the others.

## Semantic versioning

The SDK follows [SemVer as Cargo defines it](https://doc.rust-lang.org/cargo/reference/semver.html).

Every request to the Claude API uses an API version. This version of the SDK sends `2026-10-21`.

To ask a question, report a bug, or make a suggestion, [open an issue on GitHub](https://github.com/anthropics/anthropic-sdk-rust/issues).

## Additional resources

* [GitHub repository](https://github.com/anthropics/anthropic-sdk-rust)
* [Reference on docs.rs](https://docs.rs/anthropic)
* [API overview](https://platform.claude.com/docs/en/api/overview)
* [Streaming messages](https://platform.claude.com/docs/en/build-with-claude/streaming)