---
title: Authenticate the Terraform provider
url: https://platform.claude.com/docs/en/cli-sdks-libraries/sdks/terraform/authentication
description: Give the Terraform provider a credential in a pipeline or at a terminal, and use more than one identity.
---

Before you set up a credential, check [Credentials for each resource](https://platform.claude.com/docs/en/cli-sdks-libraries/sdks/terraform/behavior#credentials-for-each-resource) for the scope that your resources need. Use [Workload Identity Federation](https://platform.claude.com/docs/en/manage-claude/workload-identity-federation) for pipelines and other automation. Use an `ant auth login` profile when you run Terraform yourself at a terminal. Provider blocks and credentials on this page are for the Claude API except for those in the [Cloud platforms](https://platform.claude.com/docs/en/cli-sdks-libraries/sdks/terraform/authentication#cloud-platforms) section.

## Run Terraform from a pipeline

1. [Set up federation](https://platform.claude.com/docs/en/manage-claude/workload-identity-federation#set-up-federation) to create a service account, an issuer, and a rule. To create all three with Terraform instead, first sign in with `ant auth login --profile admin --scope org:admin`. Then apply [Example: a team’s workspace and CI identity](https://platform.claude.com/docs/en/cli-sdks-libraries/sdks/terraform/authentication#example-a-teams-workspace-and-ci-identity) once at a terminal.
2. In the job, save the workload’s identity token to a file. The guide for your [identity provider](https://platform.claude.com/docs/en/manage-claude/workload-identity-federation#identity-providers) shows where the token comes from.
3. Write a [federation profile](https://platform.claude.com/docs/en/manage-claude/wif-reference#federation-profile-example) that names your rule, service account, organization, and token file. If the rule covers all workspaces or more than one, the profile file’s `workspace_id` setting names the workspace to use. Save it as `configs/<name>.json` in the [configuration directory](https://platform.claude.com/docs/en/manage-claude/wif-reference#configuration-directory).
4. Set `ANTHROPIC_PROFILE` to `<name>`.

If your job or shell exports `ANTHROPIC_API_KEY` or `ANTHROPIC_AUTH_TOKEN`, remove that variable from the job or shell. Unless the provider block sets `profile`, a variable that’s set wins over a profile, and the provider prints no warning.

Use a profile rather than the [federation environment variables](https://platform.claude.com/docs/en/manage-claude/wif-reference#environment-variables), or `terraform apply` fails on GitHub Actions. `terraform apply` connects twice, once to plan and once to apply. By default, the API accepts a GitHub Actions identity token only one time (see [JWT verification](https://platform.claude.com/docs/en/manage-claude/wif-reference#jwt-verification)), so the second connection needs the access token that a profile saves.

## Run Terraform at a terminal

At a terminal, run [`ant auth login`](https://platform.claude.com/docs/en/cli-sdks-libraries/cli/authentication#interactive-login). Each login makes its profile the active one, so the provider finds it with no variable to set. A variable earlier in the [lookup order](https://platform.claude.com/docs/en/cli-sdks-libraries/sdks/terraform/behavior#credential-lookup-order), such as `ANTHROPIC_API_KEY`, wins over a login, so unset it.

If you can use neither federation nor a login, see [Authentication](https://platform.claude.com/docs/en/manage-claude/authentication) for other ways to authenticate.

## Pin the provider to one credential

For the order in which the provider looks for a credential, see [Credential lookup order](https://platform.claude.com/docs/en/cli-sdks-libraries/sdks/terraform/behavior#credential-lookup-order).

To make a configuration always use one profile, set `profile` in the provider block. The block then ignores every other credential in the environment.

Don’t write a key or token in the provider block, because anything you write there also ends up in plan files.

## Organization credentials

On the Claude API, a [Workload Identity Federation profile](https://platform.claude.com/docs/en/manage-claude/wif-reference#profile-configuration-file) can manage the [organization resources](https://platform.claude.com/docs/en/cli-sdks-libraries/sdks/terraform/behavior#organization-resources), within the limits in [Permissions and constraints](https://platform.claude.com/docs/en/manage-claude/wif-admin-api#permissions-and-constraints). The profile’s federation rule must grant the `org:admin` scope, and must target a service account whose `organization_role` is `admin`. `developer`, the default, isn’t enough. Create the `org:admin` rule in the Claude Console, as [Bootstrap a workload to manage WIF](https://platform.claude.com/docs/en/manage-claude/wif-admin-api#bootstrap-a-workload-to-manage-wif) describes.

At a terminal, an organization admin can sign in with `ant auth login --profile admin --scope org:admin` (see [Admin access](https://platform.claude.com/docs/en/cli-sdks-libraries/cli/authentication#admin-access)). That makes `admin` the active profile. To switch back, run `ant profile activate default`.

Don’t keep a long-lived organization admin credential on a shared runner. Provisioners, external data sources, and other providers in the same configuration can read credentials from the environment.

### Example: a team’s workspace and CI identity

This example is based on [`organization/federated-ci`](https://github.com/anthropics/terraform-provider-anthropic/tree/main/examples/organization/federated-ci) in the provider’s repository. It sets up a team: a workspace, a service account with the developer role there, a federation issuer, and a federation rule. The issuer and rule let the team’s GitHub Actions workflows act as the service account, with no stored credential.

Declare and set the variables `github_repository_id` and `github_repository_owner_id` as strings that hold the numeric IDs of the team’s GitHub repository and its owner. To find both IDs, run `gh api repos/example-org/research-agents --jq '.id, .owner.id'`, replacing `example-org/research-agents` with your repository’s full name. The command prints the repository’s ID, then its owner’s.

The example’s resource blocks use the default provider block, so sign in with `ant auth login --profile admin --scope org:admin` before you apply. You need the aliased block from [Manage organization and workspace resources together](https://platform.claude.com/docs/en/cli-sdks-libraries/sdks/terraform/authentication#manage-organization-and-workspace-resources-together) only if your configuration also manages [Managed Agents resources](https://platform.claude.com/docs/en/cli-sdks-libraries/sdks/terraform/behavior#managed-agents-resources) in a workspace that already exists. For a workspace that Terraform creates, see [Use a workspace that Terraform creates](https://platform.claude.com/docs/en/cli-sdks-libraries/sdks/terraform/authentication#use-a-workspace-that-terraform-creates).

If your organization already has an issuer for GitHub Actions, don’t create one. Bring it under Terraform as [Import existing resources](https://platform.claude.com/docs/en/cli-sdks-libraries/sdks/terraform/operations#import-existing-resources) describes, and set `name` to the name that it has. If that issuer backs a rule with the `org:admin` scope, make any later change to the issuer in the Claude Console.

Add these resource blocks to the configuration from [Add the provider block](https://platform.claude.com/docs/en/cli-sdks-libraries/sdks/terraform#add-the-provider-block):

```hcl
resource "anthropic_workspace" "research" {
  name = "research"
}

resource "anthropic_service_account" "ci" {
  name        = "research-ci"
  description = "Deploys the research team's agents from CI."

  # A rename replaces the account, and the API won't archive the old one while
  # the federation rule later in this example still targets it.
  lifecycle {
    create_before_destroy = true
  }
}

resource "anthropic_workspace_service_account" "ci" {
  workspace_id       = anthropic_workspace.research.id
  service_account_id = anthropic_service_account.ci.id
  workspace_role     = "workspace_developer"
}

# GitHub's OIDC issuer. Its signing keys come from OIDC discovery.
resource "anthropic_federation_issuer" "github" {
  name       = "github-actions"
  issuer_url = "https://token.actions.githubusercontent.com"
}

# This rule applies when a push to the repository's main branch starts a
# workflow run. The run exchanges its OIDC token for a short-lived access
# token that acts as the service account in the workspace. The rule matches
# claims, not the token's subject, because GitHub Actions writes the subject
# in more than one format.
resource "anthropic_federation_rule" "deploy" {
  name      = "research-deploy"
  issuer_id = anthropic_federation_issuer.github.id
  match = {
    claims = {
      repository_id       = var.github_repository_id
      repository_owner_id = var.github_repository_owner_id
      ref                 = "refs/heads/main"
      event_name          = "push"
    }
  }
  oauth_scope = "workspace:developer"
  target = {
    service_account = { service_account_id = anthropic_service_account.ci.id }
  }
  workspace_id = anthropic_workspace.research.id
}

# The workflow authenticates with this rule.
output "federation_rule_id" {
  value = anthropic_federation_rule.deploy.id
}
```

A service account is only an identity. What it can do comes from its workspace memberships and from the federation rules that target it. A token gets only what both the rule’s `oauth_scope` and the service account’s `organization_role` allow. `organization_role` is an optional argument that sets the account’s role in the organization. The example doesn’t set it, so the account gets the default, `developer`. For details, see [Permission boundaries](https://platform.claude.com/docs/en/manage-claude/wif-reference#permission-boundaries).

To run Terraform from the team’s workflow, follow the steps in [Run Terraform from a pipeline](https://platform.claude.com/docs/en/cli-sdks-libraries/sdks/terraform/authentication#run-terraform-from-a-pipeline). The rule’s scope is `workspace:developer`, so that workflow can manage resources inside the workspace, but not organization resources such as those in this example.

### Manage organization and workspace resources together

Give each provider block only the access it needs. [Credentials for each resource](https://platform.claude.com/docs/en/cli-sdks-libraries/sdks/terraform/behavior#credentials-for-each-resource) shows which credential each resource accepts. To manage organization resources and [Managed Agents resources](https://platform.claude.com/docs/en/cli-sdks-libraries/sdks/terraform/behavior#managed-agents-resources) in one configuration, use two provider blocks:

* The default provider block from [Add the provider block](https://platform.claude.com/docs/en/cli-sdks-libraries/sdks/terraform#add-the-provider-block) has no alias. Every resource without a `provider` line uses this block. At a terminal, this block uses the active profile, so make that a workspace login. Run `ant profile activate default`. If you have no profile named `default`, run `ant auth login --profile default` instead.
* A second block has an alias, and its `profile` argument names the organization-level profile. This block can’t set `workspace_id`. Each organization resource or data source names this block in its `provider` line.

This example shows the second block, and a resource that uses it:

```hcl
# The profile from `ant auth login --profile admin --scope org:admin`.
provider "anthropic" {
  alias           = "admin"
  organization_id = var.organization_id
  profile         = "admin"
}

resource "anthropic_workspace" "research" {
  provider = anthropic.admin
  name     = "research"
}
```

The default block’s Managed Agents resources go in the workspace its credential acts in, which must exist before you plan. For a workspace that Terraform creates, see [Use a workspace that Terraform creates](https://platform.claude.com/docs/en/cli-sdks-libraries/sdks/terraform/authentication#use-a-workspace-that-terraform-creates).

## Use a workspace that Terraform creates

To manage [Managed Agents resources](https://platform.claude.com/docs/en/cli-sdks-libraries/sdks/terraform/behavior#managed-agents-resources) in a workspace that Terraform creates, use two configurations. One `terraform apply` can’t both create the workspace and manage those resources, because the provider authenticates before it plans, and the credential determines the workspace. The first configuration creates the workspace and a federation rule for it, as [Example: a team’s workspace and CI identity](https://platform.claude.com/docs/en/cli-sdks-libraries/sdks/terraform/authentication#example-a-teams-workspace-and-ci-identity) does. The second runs with a credential for that workspace.

Set `workspace_id` in the second configuration’s provider block, so that the provider stops if the credential acts in another workspace. For a personal or service account key scoped to the organization, `workspace_id` determines the workspace instead of the credential.

## Multiple identities

To work as more than one identity in a single configuration, give each extra identity its own aliased provider block. A resource then selects a block with `provider`, and a module with `providers`:

```hcl
# Identity 1: whatever the environment provides, such as a federation
# profile in ANTHROPIC_PROFILE or the active `ant auth login` profile.
provider "anthropic" {
  organization_id = var.organization_id
}

# Identity 2: the `ant auth login --profile research` profile and
# nothing else, in a different organization.
provider "anthropic" {
  alias           = "research"
  organization_id = var.research_organization_id
  profile         = "research"
}

module "research" {
  source    = "./modules/research"
  providers = { anthropic = anthropic.research }
}
```

The [`managed-agents/multiple-identities`](https://github.com/anthropics/terraform-provider-anthropic/tree/main/examples/managed-agents/multiple-identities) example in the provider’s repository shows the full pattern, including a module used twice.

After `ant auth login --profile research`, the first block also uses the research profile, unless an environment variable comes earlier in the [lookup order](https://platform.claude.com/docs/en/cli-sdks-libraries/sdks/terraform/behavior#credential-lookup-order). That profile belongs to a different organization, so the provider stops with an error before any plan or apply. To switch back, run `ant profile activate default`.

## Pin a federation rule to its workload

* Match on `claims` that identify the workload, such as the repository, its owner, the branch or environment, and the event that started the run. Prefer claims that hold IDs over names, because someone can reuse a name after a rename or a deletion.
* Some issuers serve many customers, such as the issuer of a hosted CI service. There, every rule must name your own organization, project, or repository on that platform. Otherwise, the rule would accept tokens from every customer of that issuer.
* The API rejects that kind of rule on certain shared issuers, such as GitHub Actions and GitLab.com. Don’t rely on that check for other issuers. On GitHub Actions, use the `repository_id` claim to identify your repository.
* Use a `subject_prefix` if your issuer always writes the subject in the same format. The prefix should name your organization or project, and the branch or environment. Without a trailing `*`, a `subject_prefix` must equal the whole subject.
* Set `audience` only if your workloads mint tokens with a custom audience.
* Prefer `workspace_id` over `applies_to_all_workspaces`, unless the rule must apply to every workspace in the organization.
* Let an issuer find its signing keys through OIDC discovery. Avoid setting inline keys in the issuer’s `jwks` attribute. Inline keys rotate only when you change the configuration.

For how each match field works, see [Rule matching semantics](https://platform.claude.com/docs/en/manage-claude/wif-reference#rule-matching-semantics).

Through the API, a rule’s `oauth_scope` can only be `workspace:developer` or `workspace:inference`. Manage rules with any other scope, such as `org:admin`, in the Claude Console. See [Permissions and constraints](https://platform.claude.com/docs/en/manage-claude/wif-admin-api#permissions-and-constraints).

Set a rule’s `issuer_id` and `target.service_account.service_account_id` by reference, as in `issuer_id = anthropic_federation_issuer.github.id`, not as literal strings. That way, Terraform destroys the rule before the issuer or the service account. The API can’t archive an issuer or a service account while a rule that isn’t archived refers to it.

## Cloud platforms

To manage resources on a cloud platform, set `platform` in the provider block. The [Terraform Registry](https://registry.terraform.io/providers/anthropics/anthropic/latest/docs) lists every argument. For each platform’s resources, see [Resources on each cloud platform](https://platform.claude.com/docs/en/cli-sdks-libraries/sdks/terraform/behavior#resources-on-each-cloud-platform).

### Claude Platform on AWS

Create your first workspace in the AWS Console. To find its ID, see [Obtain your workspace ID](https://platform.claude.com/docs/en/build-with-claude/claude-platform-on-aws#obtain-your-workspace-id). Set `aws_region` to the [workspace’s AWS region](https://platform.claude.com/docs/en/build-with-claude/claude-platform-on-aws#workspace-scoping).

All of these arguments are required:

```hcl
provider "anthropic" {
  platform       = "aws"
  aws_region     = "us-west-2"
  aws_account_id = "123456789012"
  workspace_id   = "wrkspc_01AbCdEf23GhIj"
}
```

The provider signs requests with AWS credentials from the [default AWS credential provider chain](https://platform.claude.com/docs/en/build-with-claude/claude-platform-on-aws#sig-v4-authentication), or from the profile in `aws_profile`. It stops unless they belong to the account in `aws_account_id`. The credentials also need the permissions in [IAM policies](https://platform.claude.com/docs/en/build-with-claude/claude-platform-on-aws#iam-policies).

`anthropic_workspace` creates a workspace in the block’s `aws_region`. To use that workspace, apply the resource in one configuration. Then put the workspace’s ID in the provider block of a second configuration.

### Claude Models on Google Cloud (Anthropic managed)

Use the Default Workspace, or [create another workspace](https://platform.claude.com/docs/en/build-with-claude/claude-models-on-google-cloud/anthropic-managed#workspaces) in the Claude Console or with `anthropic_workspace` in a separate configuration. To find a workspace’s ID, see [Find your workspace ID](https://platform.claude.com/docs/en/build-with-claude/claude-models-on-google-cloud/anthropic-managed#find-your-workspace-id).

All of these arguments are required:

```hcl
provider "anthropic" {
  platform             = "google_cloud"
  google_cloud_project = "my-project-id"
  workspace_id         = "wrkspc_01AbCdEf23GhIj"
}
```

The provider authenticates with [Application Default Credentials](https://platform.claude.com/docs/en/build-with-claude/claude-models-on-google-cloud/anthropic-managed#authentication). The account behind them needs an [IAM role](https://platform.claude.com/docs/en/build-with-claude/claude-models-on-google-cloud/anthropic-managed#iam-roles) on the project. Resources that act on your whole organization, such as `anthropic_external_key` and `anthropic_workspace`, need `roles/claude.admin`.

### Claude Managed Agents on Amazon Bedrock

To set up your AWS account, see [Claude Managed Agents for Amazon Bedrock](https://platform.claude.com/docs/en/managed-agents/amazon-bedrock#set-up-your-aws-account). Set `aws_region` to one of the [AWS regions where Claude Managed Agents is available](https://platform.claude.com/docs/en/build-with-claude/claude-in-amazon-bedrock#claude-managed-agents-regions).

All of these arguments are required except `workspace_id`:

```hcl
provider "anthropic" {
  platform       = "bedrock"
  aws_region     = "us-east-1"
  aws_account_id = "123456789012"
  workspace_id   = "proj_01AbCdEf23GhIj"
}
```

`workspace_id` names the Amazon Bedrock project: `default`, or an ID that starts with `proj_`. It defaults to `default`, and the provider doesn’t check that the project exists. The provider doesn’t create IAM roles or Amazon Bedrock projects.

The provider signs requests with AWS credentials from the default AWS credential provider chain, or from the profile in `aws_profile`. It stops unless they belong to the account in `aws_account_id`. Unset `AWS_BEARER_TOKEN_BEDROCK`: Claude Managed Agents doesn’t accept an Amazon Bedrock API key, so the provider stops if it’s set.

If your AWS account doesn’t have Claude Managed Agents in `aws_region`, a run that reads or deletes a resource stops with `Cannot tell whether the resource exists`. The same happens if the project doesn’t exist. Either way, the resource stays in state. Check `aws_region` and `workspace_id`, and run the command again. Run `terraform state rm` only if the resource is gone.

These arguments aren’t available on this platform:

* `organization_id`
* `profile`
* `api_key`
* `auth_token`
* `base_url`