---
title: How the Terraform provider behaves
url: https://platform.claude.com/docs/en/cli-sdks-libraries/sdks/terraform/behavior
description: "Facts to look up about the Anthropic Terraform provider: where it finds credentials, what destroy does, and what state holds."
---

## Credential lookup order

The provider uses the first credential it finds, in this order:

1. `profile`, `api_key`, or `auth_token` in the provider block.
2. The `ANTHROPIC_API_KEY` environment variable.
3. The `ANTHROPIC_AUTH_TOKEN` environment variable.
4. The profile named by `ANTHROPIC_PROFILE`.
5. The [federation environment variables](https://platform.claude.com/docs/en/manage-claude/wif-reference#environment-variables).
6. The active profile.

## Organization pin

On the Claude API, every provider block requires `organization_id`. The cloud platforms use other arguments, as [Cloud platforms](https://platform.claude.com/docs/en/cli-sdks-libraries/sdks/terraform/authentication#cloud-platforms) describes. Find the ID on the [Organization settings](https://platform.claude.com/settings/organization) page in the Claude Console, or in the output of `ant auth status`.

Before it plans or applies anything, the provider confirms that its credentials belong to that organization, and stops if they don’t:

```text wrap
the configured credentials belong to organization 11111111-..., but the
provider is pinned to organization_id = 00000000-...; refusing to plan or
apply. Use credentials for that organization or update organization_id
```

If you switch organizations, the provider can stop with `Resource belongs to another organization`, but if the plan would create a resource again, applying it leaves the original outside Terraform.

The provider reads its `organization_id` and `workspace_id` arguments only from the provider block. The `ANTHROPIC_ORGANIZATION_ID` and `ANTHROPIC_WORKSPACE_ID` [federation environment variables](https://platform.claude.com/docs/en/manage-claude/wif-reference#environment-variables), and a profile file’s settings of the same names, belong to the credential. A profile’s `workspace_id`, for example, names the workspace to sign in to.

## Workspace pin

`workspace_id` is optional on the Claude API, and checks the workspace as well:

```hcl
provider "anthropic" {
  organization_id = "00000000-0000-0000-0000-000000000000"
  workspace_id    = "wrkspc_00000000000000000000000"
}
```

Find the ID under [Workspaces in the Claude Console](https://platform.claude.com/settings/workspaces).

The credential determines which workspace the provider acts in, and `workspace_id` only checks it. If the credential acts in a different workspace, the provider stops with an error. The exception is a [personal or service account key](https://platform.claude.com/docs/en/manage-claude/api-keys#key-types) scoped to the organization, which acts in the workspace that `workspace_id` names. If the key can’t use that workspace, the provider stops with an error.

Which workspace a credential acts in depends on its type and its [OAuth scopes](https://platform.claude.com/docs/en/manage-claude/wif-reference#oauth-scopes):

| Credential | Workspace that it acts in |
| ----- | ----- |
| Federation profile, unless its only scope is `org:admin` | Its rule’s workspace. If the rule covers all workspaces or more than one, the workspace in the profile file’s own `workspace_id` setting, not the provider block’s. |
| Login, unless its only scope is `org:admin` | The workspace that you picked when you signed in. Otherwise, the organization’s default workspace. To use another workspace, see [Switch between workspaces](https://platform.claude.com/docs/en/cli-sdks-libraries/cli/authentication#switch-between-workspaces). |
| Workspace-scoped [Developer API key](https://platform.claude.com/docs/en/manage-claude/api-keys#key-types) | The workspace it’s scoped to. |
| Federation or login token whose only scope is `org:admin` | None. |
| Admin API key | None. |

The credentials in the last two rows are organization-level. A block that uses one can’t set `workspace_id`.

Some [personal keys and service account keys](https://platform.claude.com/docs/en/manage-claude/api-keys#key-types) are scoped to the organization, not to one workspace. The provider treats such a key as an organization-level credential unless the block sets `workspace_id`. With `workspace_id`, the key can also manage the [organization resources that accept it](https://platform.claude.com/docs/en/cli-sdks-libraries/sdks/terraform/behavior#credentials-for-each-resource).

A login with only `org:admin` isn’t tied to a workspace. A federation token with only that scope is tied to one, but you can’t pin it with `workspace_id`. For such a token to manage [organization webhooks](https://platform.claude.com/docs/en/manage-claude/organization-webhooks#before-you-begin), that workspace must be your organization’s [default workspace](https://platform.claude.com/docs/en/manage-claude/workspaces#how-workspaces-work). The table’s first row says how a federation token gets its workspace.

## Resources and what `terraform destroy` does

For each resource’s arguments and attributes, see its reference page on the [Terraform Registry](https://registry.terraform.io/providers/anthropics/anthropic/latest/docs). The provider has more resource types than these docs cover, and the Registry lists them all. Some resources have [deletion protection](https://platform.claude.com/docs/en/cli-sdks-libraries/sdks/terraform/behavior#deletion-protection), which is on by default. While it’s on, `terraform destroy` stops with an error instead of doing what the following tables say.

### Organization resources

The organization resources manage your organization’s [workspaces](https://platform.claude.com/docs/en/manage-claude/workspaces) and their members, its [service accounts and federation rules](https://platform.claude.com/docs/en/manage-claude/workload-identity-federation), its [encryption keys](https://platform.claude.com/docs/en/manage-claude/cmek), and its [OpenTelemetry destinations](https://platform.claude.com/docs/en/manage-claude/opentelemetry/api). They call the [Admin API](https://platform.claude.com/docs/en/manage-claude/admin-api). For the rest of the Admin API, such as Developer API keys, invites, and usage reports, call it directly. For a full example, see [Example: a team’s workspace and CI identity](https://platform.claude.com/docs/en/cli-sdks-libraries/sdks/terraform/authentication#example-a-teams-workspace-and-ci-identity).

| Resource | `terraform destroy` |
| ----- | ----- |
| `anthropic_workspace` | Archives the workspace and its Developer API keys permanently. |
| `anthropic_workspace_member` | Removes the user from the workspace. |
| `anthropic_service_account` | Archives the service account and its [service account keys](https://platform.claude.com/docs/en/manage-claude/api-keys#key-types) permanently. |
| `anthropic_workspace_service_account` | Removes the service account from the workspace. In the [default workspace](https://platform.claude.com/docs/en/manage-claude/workspaces#how-workspaces-work), destroy only sets the account’s role back to `workspace_user`. |
| `anthropic_federation_issuer` | Archives the issuer permanently. |
| `anthropic_federation_rule` | Archives the rule permanently. |
| `anthropic_federation_rule_workspace` | Disables the rule in that workspace. A rule with `applies_to_all_workspaces` set to `true` stays enabled there, as [Federation rules](https://platform.claude.com/docs/en/cli-sdks-libraries/sdks/terraform/behavior#federation-rules) describes. |
| `anthropic_external_key` | Deletes the key configuration, but only while no workspace, archived or not, uses the key. Attaching the key to a workspace is one-way. To stop managing the key, use a `removed` block with `lifecycle { destroy = false }`. |
| `anthropic_telemetry_destination` | Deletes the destination. |

Use `anthropic_workspace_member` for people with an organization role such as user or developer. Organization admins and billing members already hold a role in every workspace. The API rejects adding them to a workspace or removing them from one.

The `anthropic_beta_claude_tag_*` resources manage Claude Tag in Slack for a Claude Enterprise organization. They take an Enterprise Admin API key, not the credentials under [Credentials for each resource](https://platform.claude.com/docs/en/cli-sdks-libraries/sdks/terraform/behavior#credentials-for-each-resource). Give them a configuration or a provider block of their own, pinned to the Claude Enterprise organization. If other provider blocks share the configuration, set `profile` in each. Otherwise, those blocks can pick up the Enterprise Admin API key from `ANTHROPIC_API_KEY` (see [Multiple identities](https://platform.claude.com/docs/en/cli-sdks-libraries/sdks/terraform/authentication#multiple-identities)). See [Manage Claude Tag with Terraform](https://platform.claude.com/docs/en/manage-claude/claude-tag-api/terraform).

### Managed Agents resources

These resources set up Claude Managed Agents in the workspace that the provider acts in. You create them once, and they last across sessions. For the concepts, see the [Claude Managed Agents overview](https://platform.claude.com/docs/en/managed-agents/overview).

| Resource | `terraform destroy` | Pages that show it in Terraform |
| ----- | ----- | ----- |
| `anthropic_beta_agent` | Archives the agent permanently, and its deployments with it. To keep a deployment, first [move it to a new agent](https://platform.claude.com/docs/en/cli-sdks-libraries/sdks/terraform/operations#move-a-deployment-to-a-new-agent). | [Define your agent](https://platform.claude.com/docs/en/managed-agents/agent-setup), [Tools](https://platform.claude.com/docs/en/managed-agents/tools), [MCP connector](https://platform.claude.com/docs/en/managed-agents/mcp-connector), [Multiagent orchestration](https://platform.claude.com/docs/en/managed-agents/multiagent-orchestration) |
| `anthropic_beta_environment` | Deletes the environment. | [Cloud environment setup](https://platform.claude.com/docs/en/managed-agents/environments) |
| `anthropic_beta_vault` | Deletes the vault. | [Authenticate with vaults](https://platform.claude.com/docs/en/managed-agents/vaults) |
| `anthropic_beta_vault_credential` | Deletes the credential. | [Authenticate with vaults](https://platform.claude.com/docs/en/managed-agents/vaults) |
| `anthropic_skill` | Deletes the skill and all of its versions. | [Skills](https://platform.claude.com/docs/en/managed-agents/skills) |
| `anthropic_beta_memory_store` | Deletes the store, unless it’s [archived](https://platform.claude.com/docs/en/cli-sdks-libraries/sdks/terraform/behavior#deleted-or-archived-objects). | [Using agent memory](https://platform.claude.com/docs/en/managed-agents/memory) |
| `anthropic_beta_memory` | Deletes the document. | [Using agent memory](https://platform.claude.com/docs/en/managed-agents/memory) |
| `anthropic_beta_deployment` | Archives the deployment permanently, which ends its schedule. | [Scheduled deployments](https://platform.claude.com/docs/en/managed-agents/scheduled-deployments) |

Each `beta_` type calls a beta API. The provider sends any [beta header](https://platform.claude.com/docs/en/api/beta-headers) that every call to the API needs. To send another, such as one that a single argument needs, list it in the type’s `betas` argument, if it has one.

## Credentials for each resource

This table shows which credentials the resources on this page accept on the Claude API.

| Resources | Federation profile | Login | Workspace-scoped [Developer API key](https://platform.claude.com/docs/en/manage-claude/api-keys#key-types) | [Admin API key](https://platform.claude.com/docs/en/manage-claude/admin-api-keys) |
| ----- | ----- | ----- | ----- | ----- |
| [Managed Agents resources](https://platform.claude.com/docs/en/cli-sdks-libraries/sdks/terraform/behavior#managed-agents-resources) | [Rule with `workspace:developer`](https://platform.claude.com/docs/en/cli-sdks-libraries/sdks/terraform/authentication#run-terraform-from-a-pipeline). No other scope works. | With the default scopes, as [Run Terraform at a terminal](https://platform.claude.com/docs/en/cli-sdks-libraries/sdks/terraform/authentication#run-terraform-at-a-terminal) describes.<br />`--scope org:admin` replaces them. | Yes | No |
| [Organization resources](https://platform.claude.com/docs/en/cli-sdks-libraries/sdks/terraform/behavior#organization-resources): workspaces, workspace members, external keys, OpenTelemetry destinations, and organization user data sources | [Rule with `org:admin`](https://platform.claude.com/docs/en/cli-sdks-libraries/sdks/terraform/authentication#organization-credentials) | [`--scope org:admin`](https://platform.claude.com/docs/en/cli-sdks-libraries/sdks/terraform/authentication#organization-credentials) | No | Yes, but use an `org:admin` token to change workspace members, external keys, or OpenTelemetry destinations. |
| [Organization resources](https://platform.claude.com/docs/en/cli-sdks-libraries/sdks/terraform/behavior#organization-resources): service accounts, workspace service accounts, federation issuers, federation rules, and federation rule workspaces | [Rule with `org:admin`](https://platform.claude.com/docs/en/cli-sdks-libraries/sdks/terraform/authentication#organization-credentials) | [`--scope org:admin`](https://platform.claude.com/docs/en/cli-sdks-libraries/sdks/terraform/authentication#organization-credentials) | No | No. These endpoints need an `org:admin` token. |

In this table, a token from the [federation environment variables](https://platform.claude.com/docs/en/manage-claude/wif-reference#environment-variables) counts as a federation profile. A token in `ANTHROPIC_AUTH_TOKEN` or the block’s `auth_token` counts as the credential that it came from.

A login acts with your own role. To create, change, or destroy agents, deployments, vaults, vault credentials, or environments, you need at least a developer role. That role can be in the organization or in the workspace that the login acts in, where Workspace Limited Developer also counts. With a lower role, such as user or billing, you can read these resources, but the API refuses those changes. A login needs no developer role for memory stores and memories. For skills, it needs at least a developer role, even to read them. A [personal key](https://platform.claude.com/docs/en/manage-claude/api-keys#key-types) scoped to a workspace is limited by your role too, including on skills and on reading environments.

Some changes need the Claude Console even with `org:admin`, such as managing a federation rule that grants that scope. For the list, see [Permissions and constraints](https://platform.claude.com/docs/en/manage-claude/wif-admin-api#permissions-and-constraints).

If your federation profile or login lacks `org:admin`, the API returns “not found” for service accounts, workspace service accounts, and federation resources. You get the same answer if your login holds `org:admin` but the person it belongs to is no longer an organization admin. An API key gets a clear refusal instead.

If Terraform already manages any of these resources, it can’t tell whether they still exist. `terraform plan`, `terraform apply`, and `terraform destroy` stop with an error such as “Cannot tell whether the resource exists” and keep the resources in state.

To fix the error, give the provider block that manages the resources a credential with `org:admin`, and then run the command again. The credential’s user or service account needs the admin organization role. For instructions, see [Organization credentials](https://platform.claude.com/docs/en/cli-sdks-libraries/sdks/terraform/authentication#organization-credentials).

A [personal or service account key](https://platform.claude.com/docs/en/manage-claude/api-keys#key-types) scoped to the organization can’t manage Managed Agents resources through the provider. It also can’t manage service accounts, workspace service accounts, or federation resources. To manage workspaces, its user or service account needs the admin organization role. To change workspace members, external keys, or OpenTelemetry destinations, give the provider block a [credential with `org:admin`](https://platform.claude.com/docs/en/cli-sdks-libraries/sdks/terraform/authentication#organization-credentials) instead. If an apply replaces a destination’s credentials and the API refuses the key, the destination keeps the old ones. Its exports stop once your observability platform revokes them.

The limit on Managed Agents resources doesn’t apply if the provider block sets [`workspace_id`](https://platform.claude.com/docs/en/cli-sdks-libraries/sdks/terraform/behavior#workspace-pin).

## Resources on each cloud platform

On Claude Models on Google Cloud (Anthropic managed) and Claude Platform on AWS, the provider block’s `workspace_id` names the workspace that the provider acts in, in place of `organization_id`. That workspace must exist before you run `terraform plan`. Your cloud’s IAM, not `workspace_id`, determines what your cloud credentials can reach.

### Claude Platform on AWS

Of the resources in the tables under [Resources and what `terraform destroy` does](https://platform.claude.com/docs/en/cli-sdks-libraries/sdks/terraform/behavior#resources-and-what-terraform-destroy-does), you can use these on this platform, and any data sources they have:

* `anthropic_workspace`
* `anthropic_external_key`
* `anthropic_telemetry_destination`
* `anthropic_beta_agent`
* `anthropic_beta_environment`
* `anthropic_beta_vault`
* `anthropic_beta_vault_credential`
* `anthropic_skill`
* `anthropic_beta_memory_store`
* `anthropic_beta_memory`

You can also use these:

* `anthropic_beta_skill`
* `anthropic_beta_telemetry_destination`
* `anthropic_beta_workspace`
* `anthropic_compliance_settings`
* The `anthropic_models` data source

### Claude Models on Google Cloud (Anthropic managed)

Of the resources in the tables under [Resources and what `terraform destroy` does](https://platform.claude.com/docs/en/cli-sdks-libraries/sdks/terraform/behavior#resources-and-what-terraform-destroy-does), you can use these on this platform, and any data sources they have:

* `anthropic_workspace`
* `anthropic_external_key`
* `anthropic_telemetry_destination`
* `anthropic_beta_agent`
* `anthropic_beta_environment`
* `anthropic_beta_vault`
* `anthropic_beta_vault_credential`
* `anthropic_skill`
* `anthropic_beta_memory_store`
* `anthropic_beta_memory`
* `anthropic_beta_deployment`

You can also use these:

* `anthropic_beta_skill`
* `anthropic_beta_telemetry_destination`
* `anthropic_beta_workspace`
* `anthropic_compliance_settings`
* The `anthropic_models` data source
* The `anthropic_rate_limits` data source
* The `anthropic_workspace_rate_limits` data source

### Claude Managed Agents on Amazon Bedrock

On this platform, you can use these resources and their data sources:

* `anthropic_beta_bedrock_agent`
* `anthropic_beta_bedrock_memory_store`
* `anthropic_beta_bedrock_memory`

Here, `workspace_id` names an Amazon Bedrock project, as [Claude Managed Agents on Amazon Bedrock](https://platform.claude.com/docs/en/cli-sdks-libraries/sdks/terraform/authentication#claude-managed-agents-on-amazon-bedrock) describes. `terraform destroy` archives an agent permanently and deletes a memory store or a memory. Agents and memory stores have [deletion protection](https://platform.claude.com/docs/en/cli-sdks-libraries/sdks/terraform/behavior#deletion-protection).

## Deletion protection

While `deletion_protection` is on, the provider stops with an error instead of destroying or replacing a resource. If `terraform destroy` or a deleted resource block would destroy a protected resource, the plan fails and nothing is destroyed. Resources such as `anthropic_workspace`, `anthropic_service_account`, `anthropic_federation_rule`, and `anthropic_skill` have this argument, and each one’s page on the [Terraform Registry](https://registry.terraform.io/providers/anthropics/anthropic/latest/docs) shows it. It defaults to `true`, including for a resource that you import or that an earlier provider build created.

The provider reads the setting from state, so one apply can’t both turn protection off and destroy the resource. For the same reason, and unlike `lifecycle { prevent_destroy = true }`, protection still holds after you delete the resource block. For the steps, see [Destroy or replace a protected resource](https://platform.claude.com/docs/en/cli-sdks-libraries/sdks/terraform/operations#destroy-or-replace-a-protected-resource).

### Forced replacements

Some changes to your configuration replace a resource. While protection is on, a plan that includes such a change fails.

Terraform doesn’t tell the provider when it forces a replacement through `-replace`, `replace_triggered_by`, or a tainted resource. While protection is on, the apply fails even if the plan ran without errors. Before the apply stops, it can destroy resources that depend on the protected resource. To turn protection off first, see [Destroy or replace a protected resource](https://platform.claude.com/docs/en/cli-sdks-libraries/sdks/terraform/operations#destroy-or-replace-a-protected-resource).

### Service account name clash

In a forced replacement of a service account that has `create_before_destroy`, Terraform creates the new account before it archives the old one. Two service accounts that aren’t archived can’t share a name, so creating the new account fails. Give the new account a different `name` in the apply that replaces the old one. To rename an account, see [Rename a service account](https://platform.claude.com/docs/en/cli-sdks-libraries/sdks/terraform/operations#rename-a-service-account).

## Agent versions

Every change to an agent publishes a new version. The `version` attribute starts at 1 and increases with each apply that changes the agent. A session that names only the agent’s ID uses the latest version. A session that also names a version stays on that version.

## Multiagent settings

An agent’s `multiagent` argument takes an object whose one key is a dated type name: `multiagent = { multiagent_20261001 = { ... } }`. With the `multiagent_20261001` type, an agent can hand work to subagents, start workflow runs, and consult an advisor model. The type’s settings, `subagents`, `workflows`, and `advisor`, go inside the `multiagent_20261001` object. See [Multiagent orchestration](https://platform.claude.com/docs/en/managed-agents/multiagent-orchestration) for what each setting does.

`subagents.enabled.predefined_agents` lists the agents that the agent can delegate to, and `workflows.enabled.predefined_agents` lists the agents that a workflow can use. Both settings take the same shape: `subagents = { enabled = { predefined_agents = [...] } }`.

To turn a setting off, write `disabled = {}` inside it, as in `workflows = { disabled = {} }`. If you remove `subagents`, `workflows`, or `advisor` from your Terraform configuration, the agent keeps the value that it has.

### Entries that name an agent

An entry that names an agent takes the shape `{ agent = { id = ..., version = ... } }`. Each entry in either list determines which version of its agent runs:

* An entry such as `{ agent = { id = anthropic_beta_agent.researcher.id, version = anthropic_beta_agent.researcher.version } }` tracks the researcher, so an apply that changes the researcher also updates the list.
* An entry with only an `id` gets the agent’s latest version when you first apply the entry. It gets the latest version again whenever the entry’s position in the list changes, as when you add or remove an entry above it. It stays on its version when the agent gets a new one.
* An entry with a literal `version` stays pinned to that version.

A `{ self = {} }` entry lets the agent delegate to copies of itself.

## Skill files

`anthropic_skill` publishes a folder of files as a skill. Each `file` block sets `path`, the file’s path in the skill, and exactly one of these:

* `source`, the path of a file on disk. Binary files work.
* `content`, text written in the configuration.

Every `file` block’s `path` starts with the same top-level folder, and `SKILL.md` sits directly inside it, as in `my-skill/SKILL.md`. The folder’s name must match the `name` in the `SKILL.md` frontmatter.

Changing `display_name` or the `name` in `SKILL.md` replaces the skill, which deletes all of its versions. Turn off [deletion protection](https://platform.claude.com/docs/en/cli-sdks-libraries/sdks/terraform/behavior#deletion-protection) before you make either change.

### Skill versions

Each apply that changes a file publishes a new version, and `latest_version_id` shows the newest one. An agent that lists the skill in its `skills` argument without a `version` uses the latest version.

## Deployments

### Deployment versions

`agent` names the agent and, optionally, its version, as in `agent = { agent = { id = anthropic_beta_agent.reporter.id, version = anthropic_beta_agent.reporter.version } }`. With `version` set this way, an apply that changes the agent also moves the deployment to the new version. Without `version`, the deployment stays on its version when the agent gets a new one.

### Paused deployments

A run of an `anthropic_beta_deployment` can fail in a way that retrying won’t fix, such as when its environment or vault was archived or deleted. The API then pauses the deployment, and Terraform doesn’t resume it. The read-only `status` shows `paused`, with the reason in `paused_reason`. Fix the cause, and then unpause the deployment, as [Managing deployment lifecycle](https://platform.claude.com/docs/en/managed-agents/scheduled-deployments#managing-deployment-lifecycle) describes.

## Changes made outside Terraform

### Federation rules

A rule’s own `workspace_id` enables the rule in one workspace. Each `anthropic_federation_rule_workspace` enables the rule in one more workspace.

While `applies_to_all_workspaces` is `true`, a rule is enabled in every workspace, whatever its `workspace_ids` list holds. Creating or destroying an `anthropic_federation_rule_workspace` then only edits that list, and so do the changes in the following table.

To limit the rule to specific workspaces, set `applies_to_all_workspaces` to `false` and set the rule’s own `workspace_id` in the same apply. The rule is then enabled only in the workspaces on its `workspace_ids` list, which can hold more than the one that you set.

| Change that someone makes outside Terraform | What Terraform does |
| ----- | ----- |
| Someone disables the rule in the workspace that an `anthropic_federation_rule_workspace` names. | The next `terraform plan` shows the change. The next `terraform apply` enables the rule in that workspace again. |
| Someone enables the rule in another workspace. | Terraform does nothing, so the rule stays enabled in that workspace. A plain `terraform plan` reports no changes. `terraform plan -refresh-only` shows the added workspace in the rule’s `workspace_ids` attribute. The next `terraform apply` saves the new list in state, so no later plan shows the change. |

The [Compliance API](https://platform.claude.com/docs/en/manage-claude/compliance-api) records each of these changes and who made it.

### Skill versions published elsewhere

If someone publishes a version of the skill outside Terraform, the next plan shows a “Skill changed outside Terraform” warning. The plan can’t show what changed in the skill’s files. Terraform proposes to publish your declared files as a new version, and the next apply does that. See [Skills](https://platform.claude.com/docs/en/managed-agents/skills).

### Memory documents that agents edit

Because agents edit documents during sessions, a configuration that also manages a document’s content can overwrite their edits. For documents that agents own, add `lifecycle { ignore_changes = [content] }` to their `anthropic_beta_memory` resources. See [Using agent memory](https://platform.claude.com/docs/en/managed-agents/memory).

### Deleted or archived objects

If someone deletes or archives an object outside Terraform, the next plan warns that the object is gone and proposes to create it again. For service accounts, workspace service accounts, and federation resources, a federation profile or login without `org:admin` gets an error instead. See [Credentials for each resource](https://platform.claude.com/docs/en/cli-sdks-libraries/sdks/terraform/behavior#credentials-for-each-resource).

Terraform stops managing a memory store that someone archives. `terraform destroy` then succeeds, but leaves the store and any documents still in it. To delete them, [list stores](https://platform.claude.com/docs/en/managed-agents/memory#list-stores) with `include_archived` to find the store’s ID, and then [delete the store](https://platform.claude.com/docs/en/api/beta/memory_stores/delete) through the API.

## State and plan output

Terraform stores everything you configure in plain text in its state, and plan output shows the same values, including in pull-request comments and CI logs. Marking a value as sensitive hides it from plan output, but Terraform still stores it in state.

For organization resources, state holds:

* The layout of your workspaces and service accounts
* Your federation issuers and rules
* The identifiers of your encryption keys
* Your OpenTelemetry destinations’ endpoint URLs and header names
* Members’ names, emails, and roles, if you use the `anthropic_organization_user` or `anthropic_organization_users` data source

It holds no secrets, but it shows which people and which service accounts can act in your organization.

For Managed Agents resources, state holds agent system prompts, custom tool schemas, memory content, and skill files written as `content`. For a skill file given as `source`, state stores only its hash. Vault credential secrets and a deployment’s GitHub repository token are the exceptions: they’re write-only arguments.

### Write-only arguments

The secret arguments of an `anthropic_beta_vault_credential`, such as `token_wo` and `secret_value_wo`, are write-only. Terraform sends a write-only value to the API but never stores it in state or plans. Declare the variables that supply these arguments with `ephemeral = true`, as [Keep state and plans safe](https://platform.claude.com/docs/en/cli-sdks-libraries/sdks/terraform/operations#keep-state-and-plans-safe) explains.

Terraform can’t detect when a write-only value changes, and the API never returns secrets.

Each write-only argument has a companion `_wo_version` argument, such as `token_wo_version`. To send a new value, for example after you rotate a secret, change its `_wo_version`.

### Vault credentials

The API matches a vault credential to an agent’s MCP server by URL alone, so the credential’s `mcp_server_url` must be the same URL as the agent’s `mcp_servers` entry. Where a service supports OAuth, prefer an `mcp_oauth` credential with a refresh token over a long-lived static token.

## Error messages

When the API returns an error, the provider reports its message, its type, the endpoint, and the request ID. To report a problem, [open an issue in the provider’s GitHub repository](https://github.com/anthropics/terraform-provider-anthropic/issues), and include the request ID.

## Semantic versioning

The provider generally follows [Semantic Versioning 2.0.0](https://semver.org/spec/v2.0.0.html) conventions. Some backward-incompatible changes can ship in a minor version. Because the provider is in beta, resource types and their arguments can also change in ways that require updates to your configuration. [Commit your lock file](https://platform.claude.com/docs/en/cli-sdks-libraries/sdks/terraform/operations#pin-the-providers-release), so that you choose when to take a new release.