---
title: Operate the Terraform provider
url: https://platform.claude.com/docs/en/cli-sdks-libraries/sdks/terraform/operations
description: "Tasks for after the first apply: import existing resources, keep state and plans safe, and turn on logs."
---

## Pin the provider’s release

`terraform init` selects the newest release and records it in `.terraform.lock.hcl`. Commit that file, so that every machine uses the same release until you run `terraform init -upgrade`.

## Use the provider in a module

Any module that uses the provider’s resources or data sources needs `source = "anthropics/anthropic"` in its own `required_providers` block. Without it, Terraform searches for `hashicorp/anthropic`, and `terraform init` fails.

## Destroy or replace a protected resource

To destroy or replace a protected resource, first set `deletion_protection = false` and apply that change on its own.

Then destroy or replace the resource. After a replacement, set `deletion_protection = true` again, and apply. [Deletion protection](https://platform.claude.com/docs/en/cli-sdks-libraries/sdks/terraform/behavior#deletion-protection) explains why turning protection off needs its own apply.

## Refactor without archiving

Change a resource’s address with `moved` blocks, and stop managing one with a `removed` block with `lifecycle { destroy = false }`. Add `lifecycle { prevent_destroy = true }` to anything that a mistaken plan must never archive.

A `moved` block can’t change a resource’s type: the plan stops with `Unable to Move Resource State`. To change a workspace from `anthropic_workspace` to `anthropic_beta_workspace`, follow the steps on the [`anthropic_beta_workspace`](https://registry.terraform.io/providers/anthropics/anthropic/latest/docs/resources/beta_workspace) reference page.

## Rename a service account

A rename replaces a service account. To rename one that a federation rule targets:

1. Add `lifecycle { create_before_destroy = true }` to the service account.
2. Turn off [deletion protection](https://platform.claude.com/docs/en/cli-sdks-libraries/sdks/terraform/behavior#deletion-protection) on the service account, and apply that change on its own.
3. Change the account’s name, and apply.
4. Set `deletion_protection = true` again, and apply.

With `create_before_destroy`, Terraform creates the new account and updates the rule before it archives the old account.

## Move a deployment to a new agent

Destroying or replacing an agent permanently archives all of [its deployments](https://platform.claude.com/docs/en/managed-agents/scheduled-deployments), and the plan doesn’t show it. This happens even if the same apply points the deployments at a new agent, because by default Terraform destroys the old agent first. To keep the deployments, use two applies:

1. Add a resource block for the new agent.
2. Point each deployment’s [`agent` argument](https://platform.claude.com/docs/en/cli-sdks-libraries/sdks/terraform/behavior#deployment-versions) at the new agent. If the argument sets `version`, change that too.
3. Turn off [deletion protection](https://platform.claude.com/docs/en/cli-sdks-libraries/sdks/terraform/behavior#deletion-protection) on the old agent, and apply.
4. After that apply succeeds, remove the old agent’s resource block, and apply again.

## Attach an encryption key to a workspace

Once you attach a key to a workspace, you can’t detach or replace it.

[Grant Anthropic access to the key](https://platform.claude.com/docs/en/manage-claude/cmek#set-it-up) before you attach it to a workspace. How you attach it depends on the platform that your provider block uses, not on where the key lives:

* On the Claude API, apply the `anthropic_external_key` resource on its own and [validate the key](https://platform.claude.com/docs/en/manage-claude/cmek-admin-api#create-validate-attach). Then set `external_key_id` on the `anthropic_workspace`.
* On Claude Platform on AWS, declare the `anthropic_external_key` resource, and set `external_key_id` on an `anthropic_workspace`. Attaching checks the key, as [Set up CMEK on Claude Platform on AWS](https://platform.claude.com/docs/en/manage-claude/cmek-claude-platform-on-aws#register-the-key-with-anthropic) describes.
* On Claude Models on Google Cloud (Anthropic managed), apply the `anthropic_external_key` resource. Then verify the key and attach it in the Claude Console, as [Set up CMEK with Google Cloud KMS](https://platform.claude.com/docs/en/manage-claude/cmek-google-cloud-kms#register-the-key-with-anthropic) describes.

Once any workspace uses an `anthropic_external_key`, you can’t change that resource’s `provider_config`. To use a different key, create a new workspace with it, as [Change keys or stop using CMEK](https://platform.claude.com/docs/en/manage-claude/cmek-key-lifecycle#change-keys) describes.

## Import existing resources

You can import every resource that [How the Terraform provider behaves](https://platform.claude.com/docs/en/cli-sdks-libraries/sdks/terraform/behavior#resources-and-what-terraform-destroy-does) lists. Each resource’s reference page on the [Terraform Registry](https://registry.terraform.io/providers/anthropics/anthropic/latest/docs) shows its import ID. Add an `import` block, and then generate the resource block:

```hcl
import {
  to = anthropic_workspace.research
  id = "wrkspc_01AbCdEf23GhIj"
}
```

```bash
terraform plan -generate-config-out=generated.tf
```

The generated configuration is missing some values inside the resources that you import:

* Secrets, which can’t be imported. They go in the write-only arguments of vault credentials and of a deployment’s GitHub repository. Those arguments’ names end in `_wo`.
* Skill files, which can’t be imported. They go in each skill’s `file` blocks.
* URLs, which are sensitive, so the generated configuration leaves them `null`. They go in each agent’s `mcp_servers`, and in vault credentials’ `mcp_server_url` and `token_endpoint`.

Add these values in `generated.tf`.

An imported `anthropic_beta_telemetry_destination` keeps the request headers it sends to your observability platform, such as the platform’s API key. The generated configuration doesn’t have `headers_wo`, because the API never returns the header values. To manage them in Terraform, set `headers_wo` and a new `headers_wo_version` in the same apply.

Then run `terraform plan` to check the result, and run `terraform apply` to finish the import.

## Recover after a failed create

After a server error or a dropped connection, the provider doesn’t retry most creates, to avoid duplicates. After either one, or an interrupted apply, the object might exist but be missing from Terraform state.

Check for the object, and if it exists, import it as [Import existing resources](https://platform.claude.com/docs/en/cli-sdks-libraries/sdks/terraform/operations#import-existing-resources) describes. If you don’t import it, the next apply can create a duplicate or fail.

## Keep state and plans safe

* Store state in an encrypted, versioned, access-logged, access-controlled remote backend with locking, readable only by the pipeline that applies it. For example, use S3 with a KMS key and least-privilege IAM, GCS with a customer-managed key, or HCP Terraform.
* Never commit `.tfstate` files, and treat saved plans, and any state or plan artifacts in CI, as secrets.
* Declare the variables that supply write-only arguments with `ephemeral = true`, because a saved plan records the value of every variable that isn’t ephemeral.

HashiCorp’s [Manage sensitive data](https://developer.hashicorp.com/terraform/language/manage-sensitive-data) guide covers the rest.

## Start a session from Terraform outputs

Sessions aren’t resources. To start sessions on a schedule, use a [scheduled deployment](https://platform.claude.com/docs/en/cli-sdks-libraries/sdks/terraform/behavior#deployments) instead.

A session needs the agent’s `id` and the `environment_id`. It can also name the agent’s `version`, the `vault_ids`, and any memory stores to mount as `resources`. Output those values from your configuration.

The [`managed-agents/coding-agent`](https://github.com/anthropics/terraform-provider-anthropic/tree/main/examples/managed-agents/coding-agent) example renders the whole request body as a `session_request` output. Run `terraform output -raw session_request` to print a body that you can pass to the SDK’s method for creating a session. See [Start a session](https://platform.claude.com/docs/en/managed-agents/sessions).

## Catch changes made outside Terraform

Run `terraform plan` on a schedule to catch drift. Also run `terraform plan -refresh-only` on the same schedule. That command shows [a federation rule that someone enabled in another workspace](https://platform.claude.com/docs/en/cli-sdks-libraries/sdks/terraform/behavior#federation-rules), but only if no `terraform apply` has run since the change.

## Turn on logs

To log every request and response, set `TF_LOG_PROVIDER=DEBUG`:

```bash
TF_LOG_PROVIDER=DEBUG terraform apply 2> provider.log
```

In logged API requests and responses, the provider redacts its own credentials and every field that the schema marks as sensitive. A secret can still appear elsewhere, such as in another field or an error message, so check the log before you share it.