---
title: Terraform provider
url: https://platform.claude.com/docs/en/cli-sdks-libraries/sdks/terraform
description: Install the Anthropic Terraform provider, sign in, and apply a first configuration.
---

The Anthropic Terraform provider manages Claude Platform resources as code. Changes to them go through the same review, plan, and apply workflow as your other infrastructure.

<Note>
  The Terraform provider is in beta. Resource types and their arguments can change during the beta. [Commit your lock file](https://platform.claude.com/docs/en/cli-sdks-libraries/sdks/terraform/operations#pin-the-providers-release) to choose when you adopt the changes.
</Note>

## Requirements

* [Terraform 1.11 or later](https://developer.hashicorp.com/terraform/install)
* The [`ant` CLI](https://platform.claude.com/docs/en/cli-sdks-libraries/cli/quickstart#installation)
* For Managed Agents resources, an organization with access to [Claude Managed Agents](https://platform.claude.com/docs/en/managed-agents/overview)

## Add the provider block

`terraform init` installs the provider from the [Terraform Registry](https://registry.terraform.io/providers/anthropics/anthropic/latest/docs).

In an empty directory, create `main.tf` with a `terraform` block and a provider block:

```hcl
terraform {
  required_providers {
    anthropic = {
      source = "anthropics/anthropic"
    }
  }
}

variable "organization_id" {
  type = string
}

# Pins this configuration to one organization. Every plan verifies
# that the credentials belong to it, and refuses to proceed otherwise.
provider "anthropic" {
  organization_id = var.organization_id
}
```

`anthropics/anthropic` is the only official source address for this provider. A provider runs with access to your Anthropic credentials, and one installed from any other address could read them.

## Add an environment and an agent

Add these blocks to `main.tf`.

This example is based on the [`managed-agents/quickstart`](https://github.com/anthropics/terraform-provider-anthropic/tree/main/examples/managed-agents/quickstart) example in the provider’s repository. It creates an environment with [limited networking](https://platform.claude.com/docs/en/managed-agents/environments#networking), an agent with web search and web fetch turned off, and outputs for the IDs that a session needs:

```hcl
# Where the agent's tools run: an isolated cloud container. Limited
# networking with package managers allowed lets it reach package
# registries and code hosts only.
resource "anthropic_beta_environment" "sandbox" {
  name        = "quickstart"
  description = "Cloud sandbox for the quickstart agent."

  config = {
    cloud = {
      networking = {
        limited = {
          allow_package_managers = true
        }
      }
    }
  }
}

# An agent bundles a model, a system prompt, and tools. Every change
# publishes a new server-side version, and `version` is exported for
# pinning.
resource "anthropic_beta_agent" "assistant" {
  name        = "quickstart-assistant"
  description = "General-purpose assistant with the built-in toolset."

  model = {
    id = "claude-opus-5-6"
  }

  system = "You are a concise, careful assistant."

  # The environment's limited networking applies to web search and web
  # fetch too. With no `allowed_hosts`, they would return no pages or
  # search results, so they're turned off.
  tools = [
    {
      agent_toolset_20260401 = {
        configs = [
          { web_search = { enabled = false } },
          { web_fetch = { enabled = false } },
        ]
      }
    },
  ]
}

output "agent_id" {
  value = anthropic_beta_agent.assistant.id
}

output "environment_id" {
  value = anthropic_beta_environment.sandbox.id
}
```

## Sign in and apply

At a terminal, sign in with `ant auth login`. This command saves your login in a profile, which is a named configuration file. The provider uses that profile. If your shell exports `ANTHROPIC_API_KEY` or `ANTHROPIC_AUTH_TOKEN`, remove that variable from your shell with `unset`. Either variable overrides a login, as the [lookup order](https://platform.claude.com/docs/en/cli-sdks-libraries/sdks/terraform/behavior#credential-lookup-order) shows.

Find your organization ID on the [Organization settings](https://platform.claude.com/settings/organization) page in the Claude Console, or in the output of `ant auth status`.

```bash
ant auth login
export TF_VAR_organization_id="00000000-0000-0000-0000-000000000000"

terraform init
terraform plan
terraform apply
```

## Check for no changes

After the apply, run `terraform plan` once more. It should report `No changes`. If it proposes changes that you didn’t make, [report it as a bug](https://github.com/anthropics/terraform-provider-anthropic/issues).

## Clean up

[Deletion protection](https://platform.claude.com/docs/en/cli-sdks-libraries/sdks/terraform/behavior#deletion-protection) is on by default, so `terraform destroy` stops with an error until you turn it off. To remove what you created:

1. Add `deletion_protection = false` to both resource blocks, and run `terraform apply`.
2. Run `terraform destroy`. This deletes the environment and [archives the agent](https://platform.claude.com/docs/en/cli-sdks-libraries/sdks/terraform/behavior#managed-agents-resources).

## Additional resources

* [Authenticate the Terraform provider](https://platform.claude.com/docs/en/cli-sdks-libraries/sdks/terraform/authentication): pipelines, terminals, and several identities
* [Example: a team’s workspace and CI identity](https://platform.claude.com/docs/en/cli-sdks-libraries/sdks/terraform/authentication#example-a-teams-workspace-and-ci-identity): organization resources, and the sign-in that they need
* [Organization resources](https://platform.claude.com/docs/en/cli-sdks-libraries/sdks/terraform/behavior#organization-resources): each resource, and what destroy does to it
* [Managed Agents resources](https://platform.claude.com/docs/en/cli-sdks-libraries/sdks/terraform/behavior#managed-agents-resources): each resource, and the Managed Agents pages that show it in Terraform
* [Operate the Terraform provider](https://platform.claude.com/docs/en/cli-sdks-libraries/sdks/terraform/operations): tasks after the first apply, such as imports, safe state, and logs
* [How the Terraform provider behaves](https://platform.claude.com/docs/en/cli-sdks-libraries/sdks/terraform/behavior): credentials, what destroy does, and what state holds
* [GitHub repository](https://github.com/anthropics/terraform-provider-anthropic)
* [Terraform Registry](https://registry.terraform.io/providers/anthropics/anthropic/latest/docs)
